# Build an MCP client
Source: https://modelcontextprotocol.io/docs/2026-07-28/develop/build-client

Get started building your own client that can integrate with all MCP servers.

In this tutorial, you'll learn how to build an LLM-powered chatbot client that connects to MCP servers.

Before you begin, it helps to have gone through our [Build an MCP Server](/docs/2026-07-28/develop/build-server) tutorial so you can understand how clients and servers communicate.

> [tab] Python
>
> [You can find the complete code for this tutorial here.](https://github.com/modelcontextprotocol/quickstart-resources/tree/main/mcp-client-python)
>
> ## System Requirements
>
> Before starting, ensure your system meets these requirements:
>
> * macOS, Windows, or Linux computer
> * Python 3.11 or higher installed
> * Latest version of `uv` installed
> * You must use the [Python MCP SDK](https://github.com/modelcontextprotocol/python-sdk) 2.4.0 or higher (see the [SDK documentation](https://py.sdk.modelcontextprotocol.io/))
>
> ## Setting Up Your Environment
>
> First, create a new Python project with `uv`:
>
> ```bash macOS/Linux theme={null}
> # Create project directory
> uv init mcp-client
> cd mcp-client
>
> # Create virtual environment
> uv venv
>
> # Activate virtual environment
> source .venv/bin/activate
>
> # Install required packages
> uv add mcp anthropic python-dotenv
>
> # Create our main file
> touch client.py
> ```
>
> ```powershell Windows theme={null}
> # Create project directory
> uv init mcp-client
> cd mcp-client
>
> # Create virtual environment
> uv venv
>
> # Activate virtual environment
> .venv\Scripts\activate
>
> # Install required packages
> uv add mcp anthropic python-dotenv
>
> # Create our main file
> new-item client.py
> ```
>
> ## Setting Up Your API Key
>
> You'll need an Anthropic API key from the [Claude Console](https://platform.claude.com/keys/api-keys).
>
> Create a `.env` file to store it:
>
> ```bash theme={null}
> echo "ANTHROPIC_API_KEY=your-api-key-goes-here" > .env
> ```
>
> Add `.env` to your `.gitignore`:
>
> ```bash theme={null}
> echo ".env" >> .gitignore
> ```
>
> > [!WARNING]
> >
> > Make sure you keep your `ANTHROPIC_API_KEY` secure!
>
> ## Creating the Client
>
> ### Imports and Setup
>
> First, let's set up our imports and constants in `client.py`:
>
> ```python theme={null}
> import asyncio
> import json
> import os
> import signal
> import sys
> from contextlib import AsyncExitStack
>
> from anthropic import Anthropic
> from dotenv import load_dotenv
> from mcp import Client, MCPError, StdioServerParameters
> from mcp_types import CallToolResult, EmbeddedResource, ImageContent, Implementation, TextContent, TextResourceContents
>
> load_dotenv()  # load environment variables from .env
>
> ANTHROPIC_MODEL = "claude-haiku-5-5"
> # The model thinks adaptively unless told otherwise, and max_tokens caps thinking
> # plus the reply, so leave room for both.
> MAX_TOKENS = 10000
> MAX_TOOL_TURNS = 10
> SYSTEM_PROMPT = "You are a helpful assistant. Use the available tools when they help answer the question."
> # Image types the Messages API accepts.
> SUPPORTED_IMAGE_TYPES = {"image/jpeg", "image/png", "image/gif", "image/webp"}
> ```
>
> `mcp_types` holds the protocol's types. It is installed along with `mcp`.
>
> ### Basic Client Structure
>
> Next, let's create the class that holds the connection and the conversation:
>
> ```python theme={null}
> class MCPClient:
>     def __init__(self):
>         # Initialize session and client objects
>         self.client: Client | None = None
>         self.exit_stack = AsyncExitStack()
>         self._anthropic: Anthropic | None = None
>         self.tools: list[dict] = []
>         self.messages: list[dict] = []
>
>     @property
>     def anthropic(self) -> Anthropic:
>         """Lazy-initialize Anthropic client when needed"""
>         if self._anthropic is None:
>             self._anthropic = Anthropic(api_key=os.getenv("ANTHROPIC_API_KEY"))
>         return self._anthropic
> ```
>
> `Client` is the single object your program talks to the server through. Listing the tools and calling one are both methods on it. `messages` holds the conversation, so Claude can answer follow-up questions.
>
> The methods in the following sections go inside the `MCPClient` class, so indent them one level when you add them.
>
> ### Server Connection Management
>
> Next, we'll add the method that connects to a server:
>
> ```python theme={null}
> async def connect_to_server(self, server_command: list[str]):
>     """Connect to an MCP server
>
>     Args:
>         server_command: The command that starts the server, and its arguments
>     """
>     server_params = StdioServerParameters(command=server_command[0], args=server_command[1:])
>
>     # Client launches the command itself when given StdioServerParameters.
>     # "auto", the SDK's default, probes server/discover, falling back to the
>     # 2025-11-25 handshake.
>     self.client = await self.exit_stack.enter_async_context(
>         Client(
>             server_params,
>             mode="auto",
>             client_info=Implementation(name="mcp-client-python", version="1.0.0"),
>         )
>     )
>
>     # The tools are listed once, here; this client doesn't follow later changes.
>     response = await self.client.list_tools()
>     self.tools = [
>         {"name": tool.name, "description": tool.description, "input_schema": tool.input_schema}
>         for tool in response.tools
>     ]
>     print(
>         f"\nConnected over protocol {self.client.protocol_version} with tools:",
>         [tool.name for tool in response.tools],
>     )
> ```
>
> `StdioServerParameters` describes the command that starts the server. Given one, `Client` launches the server as a subprocess, talks to it over stdio, and agrees a protocol version with it. The `AsyncExitStack` keeps the connection open after this method returns, until `cleanup` closes it.
>
> ### Converting Tool Results
>
> MCP and the Messages API use different content blocks, so a tool result has to be converted before it goes to Claude. Add this function above the `MCPClient` class:
>
> ```python theme={null}
> def tool_result_content(result: CallToolResult) -> list[dict]:
>     """Translate an MCP tool result into content for an Anthropic tool_result.
>
>     MCP and Anthropic content blocks differ, so each kind is converted. A kind
>     the model cannot take becomes a placeholder rather than vanishing, so the
>     model knows something was there.
>     """
>     content: list[dict] = []
>     for block in result.content:
>         if isinstance(block, TextContent):
>             content.append({"type": "text", "text": block.text})
>         elif isinstance(block, ImageContent) and block.mime_type in SUPPORTED_IMAGE_TYPES:
>             content.append(
>                 {
>                     "type": "image",
>                     "source": {"type": "base64", "media_type": block.mime_type, "data": block.data},
>                 }
>             )
>         elif isinstance(block, EmbeddedResource) and isinstance(block.resource, TextResourceContents):
>             content.append({"type": "text", "text": block.resource.text})
>         else:
>             content.append({"type": "text", "text": f"[unsupported result type: {block.type}]"})
>
>     content = [block for block in content if block.get("text") != ""]
>     has_text = any(isinstance(block, TextContent) and block.text for block in result.content)
>     if result.structured_content is not None and not has_text:
>         content.append({"type": "text", "text": json.dumps(result.structured_content)})
>
>     return content
> ```
>
> Text and supported images are passed on, and a text resource becomes its text. Anything else, such as audio, becomes a placeholder. Empty text is dropped, because the Messages API rejects empty text blocks. If a result has structured content but no text, Claude gets the structured content as JSON.
>
> ### Query Processing Logic
>
> Now let's add the core functionality for processing queries and handling tool calls:
>
> ```python theme={null}
> async def process_query(self, query: str) -> str:
>     """Process a query using Claude and available tools"""
>     history_length = len(self.messages)
>     self.messages.append({"role": "user", "content": query})
>
>     final_text = []
>
>     for turn in range(MAX_TOOL_TURNS + 1):
>         response = self.anthropic.messages.create(
>             model=ANTHROPIC_MODEL,
>             max_tokens=MAX_TOKENS,
>             system=SYSTEM_PROMPT,
>             messages=self.messages,
>             tools=self.tools,
>         )
>
>         if response.stop_reason == "refusal":
>             # Drop the refused query so a follow-up doesn't send it again.
>             del self.messages[history_length:]
>             final_text.append("[The model declined to answer; the query is not kept in history]")
>             break
>
>         final_text.extend(content.text for content in response.content if content.type == "text")
>
>         if response.stop_reason == "max_tokens":
>             final_text.append("[Reply cut off at the max_tokens limit]")
>             break
>         if response.stop_reason != "tool_use":
>             # The API rejects an empty assistant message, so an empty reply isn't kept.
>             if response.content:
>                 self.messages.append({"role": "assistant", "content": response.content})
>             break
>         if turn == MAX_TOOL_TURNS:
>             final_text.append(f"[Stopped after {MAX_TOOL_TURNS} tool-use turns]")
>             break
>
>         tool_results = []
>         for tool_use in (content for content in response.content if content.type == "tool_use"):
>             final_text.append(f"[Calling tool {tool_use.name} with args {tool_use.input}]")
>             try:
>                 # call_tool validates the result against the declared schema.
>                 result = await self.client.call_tool(tool_use.name, tool_use.input)
>             except MCPError as error:
>                 # A rejected call is the model's mistake to correct, so it goes
>                 # back as a failed tool_result rather than ending the query.
>                 # Every tool_use still needs a matching result.
>                 final_text.append(f"[{tool_use.name} failed: {error}]")
>                 tool_results.append(
>                     {
>                         "type": "tool_result",
>                         "tool_use_id": tool_use.id,
>                         "content": f"Tool call {tool_use.name} failed: {error}",
>                         "is_error": True,
>                     }
>                 )
>                 continue
>
>             # structured_content is data the application can use directly.
>             if isinstance(result.structured_content, list):
>                 final_text.append(f"[{tool_use.name} returned {len(result.structured_content)} items]")
>
>             tool_results.append(
>                 {
>                     "type": "tool_result",
>                     "tool_use_id": tool_use.id,
>                     "content": tool_result_content(result),
>                     "is_error": bool(result.is_error),
>                 }
>             )
>
>         self.messages.append({"role": "assistant", "content": response.content})
>         self.messages.append({"role": "user", "content": tool_results})
>
>     return "\n".join(final_text)
> ```
>
> The method sends the conversation to Claude and loops while Claude asks for tools. Each turn replays the assistant message exactly as Claude returned it, thinking blocks included, and answers all of its `tool_use` blocks in a single user message. The Messages API rejects a conversation where those two do not line up.
>
> `stop_reason` says why Claude stopped, and the client handles each case:
>
> * `tool_use`: Claude wants to call tools. The client runs them and continues the loop, for up to `MAX_TOOL_TURNS` rounds.
> * `max_tokens`: the reply was cut off. The client shows the partial reply, says that it is incomplete, and doesn't keep it in the conversation.
> * `refusal`: Claude declined to answer. The client says so, and removes the query from the conversation.
> * Anything else, usually `end_turn`: the client treats the reply as complete.
>
> Without these checks, a refused or cut-off reply could look like an empty answer.
>
> A tool call can fail in two ways. If the tool itself fails, `call_tool` returns a result with `is_error` set. If the call doesn't go through, for example because the server rejects it or the connection closes, `call_tool` raises an `MCPError`. Both go back to Claude as a failed tool result, so it can correct itself and try again. If a result doesn't match the tool's output schema, `call_tool` raises a different error, which ends the query and is shown to the user.
>
> ### Interactive Chat Interface
>
> Now we'll add the chat loop and cleanup functionality:
>
> ```python theme={null}
> async def chat_loop(self):
>     """Run an interactive chat loop"""
>     print("\nMCP Client Started!")
>     print("Type your queries, 'clear' to forget the conversation, or 'quit' to exit.")
>
>     while True:
>         # input() blocks, so keep it off the event loop.
>         try:
>             query = (await asyncio.to_thread(input, "\nQuery: ")).strip()
>         except EOFError:
>             break
>
>         if query.lower() == "quit":
>             break
>         if not query:
>             continue
>         if query.lower() == "clear":
>             self.messages.clear()
>             print("\nConversation cleared.")
>             continue
>
>         history_length = len(self.messages)
>         try:
>             response = await self.process_query(query)
>             print("\n" + response)
>         except Exception as e:
>             # Drop the failed query so a follow-up doesn't send it again.
>             del self.messages[history_length:]
>             print(f"\nError: {str(e)}")
> ```
>
> ```python theme={null}
> async def cleanup(self):
>     """Clean up resources"""
>     await self.exit_stack.aclose()
> ```
>
> `input()` blocks, so it runs on a worker thread. That keeps the event loop free to service the connection while you type.
>
> ### Main Entry Point
>
> Finally, we'll add the main execution logic, outside the class:
>
> ```python theme={null}
> async def main():
>     if len(sys.argv) < 2:
>         print("Usage: uv run client.py <server_command> [args...]", file=sys.stderr)
>         sys.exit(1)
>
>     client = MCPClient()
>     try:
>         await client.connect_to_server(sys.argv[1:])
>
>         # Check if we have a valid API key to continue
>         api_key = os.getenv("ANTHROPIC_API_KEY")
>         if not api_key:
>             print("\nNo ANTHROPIC_API_KEY found. To query these tools with Claude, set your API key:")
>             print("  export ANTHROPIC_API_KEY=your-api-key-here")
>             return
>
>         await client.chat_loop()
>     finally:
>         await client.cleanup()
>
>
> if __name__ == "__main__":
>     # Ctrl-C exits at once; otherwise Python waits for the thread blocked in input().
>     signal.signal(signal.SIGINT, signal.SIG_DFL)
>     asyncio.run(main())
> ```
>
> Without an API key, the client still connects and lists the server's tools, so you can check the connection first.
>
> You can find the complete `client.py` file [here](https://github.com/modelcontextprotocol/quickstart-resources/blob/main/mcp-client-python/client.py).
>
> ## Key Components Explained
>
> ### 1. Client Initialization
>
> * The `MCPClient` class holds the connection, the tool list and the conversation
> * The Anthropic client is created only when it is first needed, so the MCP connection works without an API key
>
> ### 2. Server Connection
>
> * Accepts any command that starts a stdio server, with its arguments
> * Launches the server as a subprocess
> * Uses the newest protocol version that both sides support, falling back to the `2025-11-25` handshake for older servers
> * Lists the available tools once the connection is open
>
> ### 3. Query Processing
>
> * Keeps the conversation, so follow-up questions work
> * Runs every tool call of a turn, then answers them all in one message
> * Keeps looping while Claude asks for tools, up to `MAX_TOOL_TURNS`
> * Checks `stop_reason` to report cut-off and refused replies
>
> ### 4. Interactive Interface
>
> * Provides a simple command-line interface
> * `clear` starts a new conversation, and `quit` exits
> * A failing query is reported without ending the session
>
> ### 5. Resource Management
>
> * `cleanup` closes the connection and shuts the server subprocess down
> * `main` calls it in a `finally` block, so it also runs after an error
> * Ctrl-C stops the client at once
>
> ## Common Customization Points
>
> 1. **Tool Handling**
>    * Modify `process_query()` to handle specific tool types
>    * Adjust `MAX_TOOL_TURNS` to allow more or fewer rounds of tool calls per query
>    * Add custom error handling for tool calls
>    * Implement tool-specific response formatting
> 2. **Response Processing**
>    * Customize how tool results are formatted
>    * Add response filtering or transformation
>    * Implement custom logging
> 3. **User Interface**
>    * Add a GUI or web interface
>    * Implement rich console output
>    * Add command history or auto-completion
>
> ## Running the Client
>
> To run your client, pass it the command that starts the server:
>
> ```bash theme={null}
> uv run client.py uv --directory /path/to/server run server.py # Python server
> uv run client.py node /path/to/build/index.js # Node.js server
> ```
>
> > [!NOTE]
> >
> > If you're continuing [the weather tutorial from the server quickstart](https://github.com/modelcontextprotocol/quickstart-resources/tree/main/weather-server-python), your command might look something like this: `uv run client.py uv --directory .../quickstart-resources/weather-server-python run weather.py`
>
> The client will:
>
> 1. Start the server and connect to it
> 2. List available tools
> 3. Start an interactive chat session where you can:
>    * Enter queries
>    * See tool executions
>    * Get responses from Claude
>
> Here's an example of what it should look like if connected to the weather server from the server quickstart:
>
> ![](https://mintcdn.com/mcp/4ZXF1PrDkEaJvXpn/images/client-claude-cli-python.png?fit=max\&auto=format\&n=4ZXF1PrDkEaJvXpn\&q=85\&s=686d6e0ae7c54f807827db111eaed7d4)
>
> ## How It Works
>
> When you submit a query:
>
> 1. The client adds your query to the conversation
> 2. The conversation is sent to Claude along with the tool descriptions
> 3. Claude decides which tools (if any) to use
> 4. The client executes any requested tool calls through the server
> 5. Results are sent back to Claude, and steps 3 to 5 repeat while Claude keeps asking for tools, up to `MAX_TOOL_TURNS`
> 6. Claude provides a natural language response
> 7. The response is displayed to you
>
> ## Best practices
>
> 1. **Error Handling**
>    * Check `result.is_error`, because a failing tool returns a result rather than raising
>    * Check `stop_reason`, so a cut-off or refused reply is not mistaken for a complete one
>    * Keep the tool loop capped so a query that never settles still returns
>    * Provide meaningful error messages
>    * Gracefully handle connection issues
> 2. **Resource Management**
>    * Always close the connection, for example in a `finally` block
>    * Keep it open for as long as you need the server
>    * Handle server disconnections
> 3. **Security**
>    * Store API keys securely in `.env`
>    * Validate server responses
>    * Be cautious with tool permissions
> 4. **Tool Names**
>    * Tool names can be validated according to the format specified [here](/specification/2026-07-28/server/tools#tool-names)
>    * If a tool name conforms to the specified format, it should not fail validation by an MCP client
>
> ## Troubleshooting
>
> ### Server Command Issues
>
> * Run the server command on its own first, to check that it starts
> * Use absolute paths if relative paths aren't working
> * For a Python server that is a `uv` project, use `uv --directory <folder> run <file>`, so that it runs with its own dependencies
> * For Windows users, make sure to use forward slashes (/) or escaped backslashes (\\) in the path
>
> Example of correct usage:
>
> ```bash theme={null}
> # Relative path
> uv run client.py uv --directory ./weather run weather.py
>
> # Absolute path
> uv run client.py uv --directory /Users/username/projects/weather run weather.py
>
> # Windows path (either format works)
> uv run client.py uv --directory C:/projects/weather run weather.py
> uv run client.py uv --directory C:\\projects\\weather run weather.py
> ```
>
> ### Response Timing
>
> * The first response might take up to 30 seconds to return
> * This is normal and happens while:
>   * The server initializes
>   * Claude processes the query
>   * Tools are being executed
> * Subsequent responses are typically faster
> * Don't interrupt the process during this initial waiting period
>
> ### Common Error Messages
>
> If you see:
>
> * `FileNotFoundError`: Ensure the command (`uv`, `node`) is available
> * `Connection closed`: Check your server path, and run the server command directly to see whether it starts
> * `Tool execution failed`: Verify the tool's required environment variables are set
> * `Timeout error`: Consider raising `read_timeout_seconds` on the `Client`

> [tab] TypeScript
>
> [You can find the complete code for this tutorial here.](https://github.com/modelcontextprotocol/quickstart-resources/tree/main/mcp-client-typescript)
>
> ## System Requirements
>
> Before starting, ensure your system meets these requirements:
>
> * macOS, Windows, or Linux computer
> * Node.js 24 or higher installed
> * Latest version of `npm` installed
> * You must use the [TypeScript MCP SDK](https://github.com/modelcontextprotocol/typescript-sdk) 2.0.0 or higher (see the [SDK documentation](https://ts.sdk.modelcontextprotocol.io/v2/))
>
> ## Setting Up Your Environment
>
> First, let's create and set up our project:
>
> ```bash macOS/Linux theme={null}
> # Create project directory
> mkdir mcp-client-typescript
> cd mcp-client-typescript
>
> # Initialize npm project
> npm init -y
>
> # Install dependencies
> npm install @anthropic-ai/sdk @modelcontextprotocol/client dotenv
>
> # Install dev dependencies
> npm install -D @types/node typescript
>
> # Create source file
> touch index.ts
> ```
>
> ```powershell Windows theme={null}
> # Create project directory
> md mcp-client-typescript
> cd mcp-client-typescript
>
> # Initialize npm project
> npm init -y
>
> # Install dependencies
> npm install @anthropic-ai/sdk @modelcontextprotocol/client dotenv
>
> # Install dev dependencies
> npm install -D @types/node typescript
>
> # Create source file
> new-item index.ts
> ```
>
> Update your `package.json` to set `type: "module"` and a build script:
>
> ```json package.json theme={null}
> {
>   "type": "module",
>   "scripts": {
>     "build": "tsc && node -e \"require('fs').chmodSync('build/index.js', '755')\""
>   }
> }
> ```
>
> Create a `tsconfig.json` in the root of your project:
>
> ```json tsconfig.json theme={null}
> {
>   "compilerOptions": {
>     "target": "ES2022",
>     "module": "Node16",
>     "moduleResolution": "Node16",
>     "types": ["node"],
>     "outDir": "./build",
>     "rootDir": "./",
>     "strict": true,
>     "esModuleInterop": true,
>     "skipLibCheck": true,
>     "forceConsistentCasingInFileNames": true
>   },
>   "include": ["index.ts"],
>   "exclude": ["node_modules"]
> }
> ```
>
> ## Setting Up Your API Key
>
> You'll need an Anthropic API key from the [Claude Console](https://platform.claude.com/keys/api-keys).
>
> Create a `.env` file to store it:
>
> ```bash theme={null}
> echo "ANTHROPIC_API_KEY=your-api-key-goes-here" > .env
> ```
>
> Add `.env` to your `.gitignore`:
>
> ```bash theme={null}
> echo ".env" >> .gitignore
> ```
>
> > [!WARNING]
> >
> > Make sure you keep your `ANTHROPIC_API_KEY` secure!
>
> ## Creating the Client
>
> ### Imports and Setup
>
> First, let's set up our imports and constants in `index.ts`:
>
> ```typescript theme={null}
> import Anthropic from "@anthropic-ai/sdk";
>
> import { Client, ProtocolError } from "@modelcontextprotocol/client";
> import type { CallToolResult } from "@modelcontextprotocol/client";
> import { StdioClientTransport } from "@modelcontextprotocol/client/stdio";
> import readline from "readline/promises";
>
> import dotenv from "dotenv";
>
> dotenv.config({ quiet: true }); // load environment variables from .env
>
> const ANTHROPIC_MODEL = "claude-haiku-5-5";
> // The model thinks adaptively unless told otherwise, and max_tokens caps thinking
> // plus the reply, so leave room for both.
> const MAX_TOKENS = 10000;
> const MAX_TOOL_TURNS = 10;
> const SYSTEM_PROMPT =
>   "You are a helpful assistant. Use the available tools when they help answer the question.";
>
> type ImageMediaType = Anthropic.Base64ImageSource["media_type"];
> // Image types the Messages API accepts.
> const SUPPORTED_IMAGE_TYPES = new Set<string>([
>   "image/jpeg",
>   "image/png",
>   "image/gif",
>   "image/webp",
> ] satisfies ImageMediaType[]);
> ```
>
> ### Basic Client Structure
>
> Next, let's create the class that holds the connection and the conversation:
>
> ```typescript theme={null}
> class MCPClient {
>   private mcp: Client;
>   private _anthropic: Anthropic | null = null;
>   private transport: StdioClientTransport | null = null;
>   private tools: Anthropic.Tool[] = [];
>   private messages: Anthropic.MessageParam[] = [];
>
>   constructor() {
>     // 'auto' probes server/discover, falling back to the 2025-11-25 handshake.
>     // The SDK's default is 'legacy'.
>     this.mcp = new Client(
>       { name: "mcp-client-typescript", version: "1.0.0" },
>       { versionNegotiation: { mode: "auto" } },
>     );
>   }
>
>   private get anthropic(): Anthropic {
>     // Lazy-initialize Anthropic client when needed
>     return (this._anthropic ??= new Anthropic({
>       apiKey: process.env.ANTHROPIC_API_KEY,
>     }));
>   }
> }
> ```
>
> `Client` is the single object your program talks to the server through. Listing the tools and calling one are both methods on it. `messages` holds the conversation, so Claude can answer follow-up questions.
>
> The methods in the following sections go inside the `MCPClient` class, so indent them one level when you add them.
>
> ### Server Connection Management
>
> Next, we'll add the method that connects to a server:
>
> ```typescript theme={null}
> async connectToServer(serverCommand: string[]) {
>   /**
>    * Connect to an MCP server
>    *
>    * @param serverCommand - The command that starts the server, and its arguments
>    */
>   try {
>     this.transport = new StdioClientTransport({
>       command: serverCommand[0],
>       args: serverCommand.slice(1),
>     });
>     await this.mcp.connect(this.transport);
>
>     // The tools are listed once, here; this client doesn't follow later changes.
>     const toolsResult = await this.mcp.listTools();
>     this.tools = toolsResult.tools.map((tool) => {
>       return {
>         name: tool.name,
>         description: tool.description,
>         input_schema: tool.inputSchema,
>       };
>     });
>     console.log(
>       "Connected to server with tools:",
>       this.tools.map(({ name }) => name),
>     );
>   } catch (e) {
>     console.log("Failed to connect to MCP server: ", e);
>     throw e;
>   }
> }
> ```
>
> `StdioClientTransport` takes the command that starts the server. `connect` launches the server as a subprocess, talks to it over stdio, and agrees a protocol version with it. The connection stays open until `cleanup` closes it.
>
> ### Converting Tool Results
>
> MCP and the Messages API use different content blocks, so a tool result has to be converted before it goes to Claude. Add this function above the `MCPClient` class:
>
> ```typescript theme={null}
> /**
>  * Translate an MCP tool result into content for an Anthropic tool_result.
>  *
>  * MCP and Anthropic content blocks differ, so each kind is converted. A kind
>  * the model cannot take becomes a placeholder rather than vanishing, so the
>  * model knows something was there.
>  */
> function toolResultContent(
>   result: CallToolResult,
> ): Array<Anthropic.TextBlockParam | Anthropic.ImageBlockParam> {
>   let content: Array<Anthropic.TextBlockParam | Anthropic.ImageBlockParam> = [];
>   for (const block of result.content) {
>     if (block.type === "text") {
>       content.push({ type: "text", text: block.text });
>     } else if (
>       block.type === "image" &&
>       SUPPORTED_IMAGE_TYPES.has(block.mimeType)
>     ) {
>       content.push({
>         type: "image",
>         source: {
>           type: "base64",
>           media_type: block.mimeType as ImageMediaType,
>           data: block.data,
>         },
>       });
>     } else if (block.type === "resource" && "text" in block.resource) {
>       content.push({ type: "text", text: block.resource.text });
>     } else {
>       content.push({
>         type: "text",
>         text: `[unsupported result type: ${block.type}]`,
>       });
>     }
>   }
>
>   content = content.filter(
>     (block) => block.type !== "text" || block.text !== "",
>   );
>   if (
>     result.structuredContent !== undefined &&
>     !result.content.some((block) => block.type === "text" && block.text !== "")
>   ) {
>     content.push({
>       type: "text",
>       text: JSON.stringify(result.structuredContent),
>     });
>   }
>
>   return content;
> }
> ```
>
> Text and supported images are passed on, and a text resource becomes its text. Anything else, such as audio, becomes a placeholder. Empty text is dropped, because the Messages API rejects empty text blocks. If a result has structured content but no text, Claude gets the structured content as JSON.
>
> ### Query Processing Logic
>
> Now let's add the core functionality for processing queries and handling tool calls:
>
> ```typescript theme={null}
> async processQuery(query: string) {
>   /**
>    * Process a query using Claude and available tools
>    *
>    * @param query - The user's input query
>    * @returns Processed response as a string
>    */
>   const historyLength = this.messages.length;
>   this.messages.push({ role: "user", content: query });
>   const finalText: string[] = [];
>
>   for (let turn = 0; turn <= MAX_TOOL_TURNS; turn++) {
>     const response = await this.anthropic.messages.create({
>       model: ANTHROPIC_MODEL,
>       max_tokens: MAX_TOKENS,
>       system: SYSTEM_PROMPT,
>       messages: this.messages,
>       tools: this.tools,
>     });
>
>     if (response.stop_reason === "refusal") {
>       // Drop the refused query so a follow-up doesn't send it again.
>       this.messages.length = historyLength;
>       finalText.push("[The model declined to answer; the query is not kept in history]");
>       break;
>     }
>
>     for (const block of response.content) {
>       if (block.type === "text") finalText.push(block.text);
>     }
>
>     if (response.stop_reason === "max_tokens") {
>       finalText.push("[Reply cut off at the max_tokens limit]");
>       break;
>     }
>     if (response.stop_reason !== "tool_use") {
>       // The API rejects an empty assistant message, so an empty reply isn't kept.
>       if (response.content.length > 0) {
>         this.messages.push({ role: "assistant", content: response.content });
>       }
>       break;
>     }
>     if (turn === MAX_TOOL_TURNS) {
>       finalText.push(`[Stopped after ${MAX_TOOL_TURNS} tool-use turns]`);
>       break;
>     }
>
>     const toolResults: Anthropic.ToolResultBlockParam[] = [];
>     for (const toolUse of response.content) {
>       if (toolUse.type !== "tool_use") continue;
>       const toolArgs = toolUse.input as { [x: string]: unknown } | undefined;
>       finalText.push(
>         `[Calling tool ${toolUse.name} with args ${JSON.stringify(toolArgs)}]`,
>       );
>       let result: CallToolResult;
>       try {
>         // callTool validates the result against the declared schema.
>         result = await this.mcp.callTool({
>           name: toolUse.name,
>           arguments: toolArgs,
>         });
>       } catch (error) {
>         if (!(error instanceof ProtocolError)) throw error;
>         // A rejected call is the model's mistake to correct, so it goes back
>         // as a failed tool_result rather than ending the query. Every
>         // tool_use still needs a matching result.
>         finalText.push(`[${toolUse.name} failed: ${error.message}]`);
>         toolResults.push({
>           type: "tool_result",
>           tool_use_id: toolUse.id,
>           content: `Tool call ${toolUse.name} failed: ${error.message}`,
>           is_error: true,
>         });
>         continue;
>       }
>
>       // structuredContent is data the application can use directly.
>       if (Array.isArray(result.structuredContent)) {
>         finalText.push(
>           `[${toolUse.name} returned ${result.structuredContent.length} items]`,
>         );
>       }
>
>       toolResults.push({
>         type: "tool_result",
>         tool_use_id: toolUse.id,
>         content: toolResultContent(result),
>         is_error: result.isError === true,
>       });
>     }
>
>     this.messages.push({ role: "assistant", content: response.content });
>     this.messages.push({ role: "user", content: toolResults });
>   }
>
>   return finalText.join("\n");
> }
> ```
>
> The method sends the conversation to Claude and loops while Claude asks for tools. Each turn replays the assistant message exactly as Claude returned it, thinking blocks included, and answers all of its `tool_use` blocks in a single user message. The Messages API rejects a conversation where those two do not line up.
>
> `stop_reason` says why Claude stopped, and the client handles each case:
>
> * `tool_use`: Claude wants to call tools. The client runs them and continues the loop, for up to `MAX_TOOL_TURNS` rounds.
> * `max_tokens`: the reply was cut off. The client shows the partial reply, says that it is incomplete, and doesn't keep it in the conversation.
> * `refusal`: Claude declined to answer. The client says so, and removes the query from the conversation.
> * Anything else, usually `end_turn`: the client treats the reply as complete.
>
> Without these checks, a refused or cut-off reply could look like an empty answer.
>
> A tool call can fail in two ways. If the tool itself fails, `callTool` returns a result with `isError` set. If the server rejects the call, or the result doesn't match the tool's output schema, `callTool` throws a `ProtocolError`. Both go back to Claude as a failed tool result, so it can correct itself and try again. Any other error, such as a closed connection or a timeout, ends the query and is shown to the user.
>
> ### Interactive Chat Interface
>
> Now we'll add the chat loop and cleanup functionality:
>
> ```typescript theme={null}
> async chatLoop() {
>   /**
>    * Run an interactive chat loop
>    */
>   const rl = readline.createInterface({
>     input: process.stdin,
>     output: process.stdout,
>   });
>   // rl.question() doesn't reject on stdin EOF on its own; wire its close
>   // event to an AbortSignal so EOF (Ctrl-D) unblocks it.
>   const ac = new AbortController();
>   const onClose = () => ac.abort();
>   rl.on("close", onClose);
>   // In a terminal, readline takes Ctrl-C itself; exit at once, as the other clients do.
>   rl.on("SIGINT", () => process.exit(130));
>
>   try {
>     console.log("\nMCP Client Started!");
>     console.log("Type your queries, 'clear' to forget the conversation, or 'quit' to exit.");
>
>     while (true) {
>       let message: string;
>       try {
>         message = (await rl.question("\nQuery: ", { signal: ac.signal })).trim();
>       } catch {
>         break;
>       }
>
>       if (message.toLowerCase() === "quit") break;
>       if (!message) continue;
>       if (message.toLowerCase() === "clear") {
>         this.messages = [];
>         console.log("\nConversation cleared.");
>         continue;
>       }
>
>       const historyLength = this.messages.length;
>       try {
>         const response = await this.processQuery(message);
>         console.log("\n" + response);
>       } catch (e) {
>         // Drop the failed query so a follow-up doesn't send it again.
>         this.messages.length = historyLength;
>         console.log(`\nError: ${e instanceof Error ? e.message : String(e)}`);
>       }
>     }
>   } finally {
>     rl.off("close", onClose);
>     rl.close();
>   }
> }
> ```
>
> ```typescript theme={null}
> async cleanup() {
>   /**
>    * Clean up resources
>    */
>   await this.mcp.close();
> }
> ```
>
> Pressing Ctrl-D closes the input, which ends the loop, so the client shuts the server down before it exits. Ctrl-C stops the client at once.
>
> ### Main Entry Point
>
> Finally, we'll add the main execution logic, outside the class:
>
> ```typescript theme={null}
> async function main() {
>   if (process.argv.length < 3) {
>     console.error("Usage: node build/index.js <server_command> [args...]");
>     process.exitCode = 1;
>     return;
>   }
>   const mcpClient = new MCPClient();
>   try {
>     await mcpClient.connectToServer(process.argv.slice(2));
>
>     // Check if we have a valid API key to continue
>     const apiKey = process.env.ANTHROPIC_API_KEY;
>     if (!apiKey) {
>       console.log(
>         "\nNo ANTHROPIC_API_KEY found. To query these tools with Claude, set your API key:",
>       );
>       console.log("  export ANTHROPIC_API_KEY=your-api-key-here");
>       return;
>     }
>
>     await mcpClient.chatLoop();
>   } catch (e) {
>     console.error("Error:", e);
>     await mcpClient.cleanup();
>     process.exit(1);
>   } finally {
>     await mcpClient.cleanup();
>     process.exit(0);
>   }
> }
>
> main();
> ```
>
> Without an API key, the client still connects and lists the server's tools, so you can check the connection first.
>
> You can find the complete `index.ts` file [here](https://github.com/modelcontextprotocol/quickstart-resources/blob/main/mcp-client-typescript/index.ts).
>
> ## Running the Client
>
> To run your client, build it, then pass it the command that starts the server:
>
> ```bash theme={null}
> # Build TypeScript
> npm run build
>
> # Run the client
> node build/index.js uv --directory /path/to/server run server.py # Python server
> node build/index.js node /path/to/build/index.js # Node.js server
> ```
>
> > [!NOTE]
> >
> > If you're continuing [the weather tutorial from the server quickstart](https://github.com/modelcontextprotocol/quickstart-resources/tree/main/weather-server-typescript), your command might look something like this: `node build/index.js node .../quickstart-resources/weather-server-typescript/build/index.js`
>
> **The client will:**
>
> 1. Start the server and connect to it
> 2. List available tools
> 3. Start an interactive chat session where you can:
>    * Enter queries
>    * See tool executions
>    * Get responses from Claude
>
> ## How It Works
>
> When you submit a query:
>
> 1. The client adds your query to the conversation
> 2. The conversation is sent to Claude along with the tool descriptions
> 3. Claude decides which tools (if any) to use
> 4. The client executes any requested tool calls through the server
> 5. Results are sent back to Claude, and steps 3 to 5 repeat while Claude keeps asking for tools, up to `MAX_TOOL_TURNS`
> 6. Claude provides a natural language response
> 7. The response is displayed to you
>
> ## Best practices
>
> 1. **Error Handling**
>    * Use TypeScript's type system for better error detection
>    * Check `result.isError`, because a failing tool returns a result rather than throwing
>    * Check `stop_reason`, so a cut-off or refused reply is not mistaken for a complete one
>    * Keep the tool loop capped so a query that never settles still returns
>    * Provide meaningful error messages
>    * Gracefully handle connection issues
> 2. **Resource Management**
>    * Always close the connection, for example in a `finally` block
>    * Keep it open for as long as you need the server
>    * Handle server disconnections
> 3. **Security**
>    * Store API keys securely in `.env`
>    * Validate server responses
>    * Be cautious with tool permissions
> 4. **Tool Names**
>    * Tool names can be validated according to the format specified [here](/specification/2026-07-28/server/tools#tool-names)
>    * If a tool name conforms to the specified format, it should not fail validation by an MCP client
>
> ## Troubleshooting
>
> ### Server Command Issues
>
> * Run the server command on its own first, to check that it starts
> * Use absolute paths if relative paths aren't working
> * For a Python server that is a `uv` project, use `uv --directory <folder> run <file>`, so that it runs with its own dependencies
> * For Windows users, make sure to use forward slashes (/) or escaped backslashes (\\) in the path
>
> Example of correct usage:
>
> ```bash theme={null}
> # Relative path
> node build/index.js node ./weather/build/index.js
>
> # Absolute path
> node build/index.js node /Users/username/projects/weather/build/index.js
>
> # Windows path (either format works)
> node build/index.js node C:/projects/weather/build/index.js
> node build/index.js node C:\\projects\\weather\\build\\index.js
> ```
>
> ### Response Timing
>
> * The first response might take up to 30 seconds to return
> * This is normal and happens while:
>   * The server initializes
>   * Claude processes the query
>   * Tools are being executed
> * Subsequent responses are typically faster
> * Don't interrupt the process during this initial waiting period
>
> ### Common Error Messages
>
> If you see:
>
> * `Error: Cannot find module`: Check your build folder and ensure TypeScript compilation succeeded
> * `spawn uv ENOENT` or `spawn node ENOENT`: Ensure the command (`uv`, `node`) is available
> * `Connection closed`: Check your server path, and run the server command directly to see whether it starts
> * `Tool execution failed`: Verify the tool's required environment variables are set
> * `No ANTHROPIC_API_KEY found`: Check your .env file and environment variables
> * `TypeError`: Ensure you're using the correct types for tool arguments
> * `BadRequestError`: Ensure you have enough credits to access the Anthropic API

> [tab] C#
>
> [You can find the complete code for this tutorial here.](https://github.com/modelcontextprotocol/csharp-sdk/tree/main/samples/QuickstartClient)
>
> ## System Requirements
>
> Before starting, ensure your system meets these requirements:
>
> * .NET 10.0 or higher
> * Anthropic API key (Claude)
> * Windows, Linux, or macOS
>
> ## Setting up your environment
>
> First, create a new .NET project:
>
> ```bash theme={null}
> dotnet new console -n QuickstartClient
> cd QuickstartClient
> ```
>
> Then, add the required dependencies to your project:
>
> ```bash theme={null}
> dotnet add package ModelContextProtocol
> dotnet add package Anthropic
> dotnet add package Microsoft.Extensions.Hosting
> dotnet add package Microsoft.Extensions.AI
> ```
>
> ## Setting up your API key
>
> You'll need an Anthropic API key from the [Claude Console](https://platform.claude.com/keys/api-keys).
>
> ```bash theme={null}
> dotnet user-secrets init
> dotnet user-secrets set "ANTHROPIC_API_KEY" "<your key here>"
> ```
>
> ## Creating the Client
>
> ### Basic Client Structure
>
> First, let's setup the basic client class in the file `Program.cs`:
>
> ```csharp theme={null}
> using Anthropic;
> using Microsoft.Extensions.AI;
> using Microsoft.Extensions.Configuration;
> using Microsoft.Extensions.Hosting;
> using ModelContextProtocol.Client;
>
> var builder = Host.CreateApplicationBuilder(args);
>
> builder.Configuration
>     .AddEnvironmentVariables()
>     .AddUserSecrets<Program>();
> ```
>
> This creates the beginnings of a .NET console application that can read the API key from user secrets.
>
> Next, we'll setup the MCP Client:
>
> ```csharp theme={null}
> var (command, arguments) = GetCommandAndArguments(args);
>
> var clientTransport = new StdioClientTransport(new()
> {
>     Name = "Demo Server",
>     Command = command,
>     Arguments = arguments,
> });
>
> await using var mcpClient = await McpClient.CreateAsync(clientTransport);
>
> var tools = await mcpClient.ListToolsAsync();
> foreach (var tool in tools)
> {
>     Console.WriteLine($"Connected to server with tools: {tool.Name}");
> }
> ```
>
> Add this function at the end of the `Program.cs` file:
>
> ```csharp theme={null}
> static (string command, string[] arguments) GetCommandAndArguments(string[] args)
> {
>     return args switch
>     {
>         [var script] when script.EndsWith(".py") => ("python", args),
>         [var script] when script.EndsWith(".js") => ("node", args),
>         [var script] when Directory.Exists(script) || (File.Exists(script) && script.EndsWith(".csproj")) => ("dotnet", ["run", "--project", script, "--no-build"]),
>         _ => throw new NotSupportedException("An unsupported server script was provided. Supported scripts are .py, .js, or .csproj")
>     };
> }
> ```
>
> This creates an MCP client that will connect to a server that is provided as a command line argument. It then lists the available tools from the connected server.
>
> ### Query processing logic
>
> Now let's add the core functionality for processing queries and handling tool calls:
>
> ```csharp theme={null}
> using var anthropicClient = new AnthropicClient(new() { ApiKey = builder.Configuration["ANTHROPIC_API_KEY"] })
>     .AsIChatClient("claude-haiku-5-5")
>     .AsBuilder()
>     .UseFunctionInvocation()
>     .Build();
>
> var options = new ChatOptions
> {
>     MaxOutputTokens = 10000,
>     Tools = [.. tools]
> };
>
> Console.ForegroundColor = ConsoleColor.Green;
> Console.WriteLine("MCP Client Started!");
> Console.ResetColor();
>
> PromptForInput();
> while(Console.ReadLine() is string query && !"exit".Equals(query, StringComparison.OrdinalIgnoreCase))
> {
>     if (string.IsNullOrWhiteSpace(query))
>     {
>         PromptForInput();
>         continue;
>     }
>
>     await foreach (var message in anthropicClient.GetStreamingResponseAsync(query, options))
>     {
>         Console.Write(message);
>     }
>     Console.WriteLine();
>
>     PromptForInput();
> }
>
> static void PromptForInput()
> {
>     Console.WriteLine("Enter a command (or 'exit' to quit):");
>     Console.ForegroundColor = ConsoleColor.Cyan;
>     Console.Write("> ");
>     Console.ResetColor();
> }
> ```
>
> ## Key Components Explained
>
> ### 1. Client Initialization
>
> * The client is initialized using `McpClient.CreateAsync()`, which sets up the transport type and command to run the server.
>
> ### 2. Server Connection
>
> * Supports Python, Node.js, and .NET servers.
> * The server is started using the command specified in the arguments.
> * Configures to use stdio for communication with the server.
> * Initializes the session and available tools.
>
> ### 3. Query Processing
>
> * Leverages [Microsoft.Extensions.AI](https://learn.microsoft.com/dotnet/ai/ai-extensions) for the chat client.
> * Configures the `IChatClient` to use automatic tool (function) invocation.
> * The client reads user input and sends it to Claude.
> * When Claude asks for a tool, the client calls it on the server and sends the result back to Claude.
> * The client displays Claude's response to the user.
>
> ## Running the Client
>
> To run your client with any MCP server:
>
> ```bash theme={null}
> dotnet run -- path/to/server.csproj # dotnet server
> dotnet run -- path/to/server.py # python server
> dotnet run -- path/to/server.js # node server
> ```
>
> > [!NOTE]
> >
> > If you're continuing the weather tutorial from the server quickstart, your command might look something like this: `dotnet run -- path/to/QuickstartWeatherServer`.
>
> The client will:
>
> 1. Connect to the specified server
> 2. List available tools
> 3. Start an interactive chat session where you can:
>    * Enter queries
>    * Get responses from Claude
> 4. Exit the session when done
>
> Here's an example of what it should look like if connected to the weather server quickstart:
>
> ![](https://mintcdn.com/mcp/4ZXF1PrDkEaJvXpn/images/quickstart-dotnet-client.png?fit=max\&auto=format\&n=4ZXF1PrDkEaJvXpn\&q=85\&s=fcf28dde150d6db879402ad8150c6b23)

> [tab] Ruby
>
> [You can find the complete code for this tutorial here.](https://github.com/modelcontextprotocol/quickstart-resources/tree/main/mcp-client-ruby)
>
> ## System Requirements
>
> Before starting, ensure your system meets these requirements:
>
> * macOS, Windows, or Linux computer
> * Ruby 3.2.0 or higher installed (required by the [Anthropic SDK](https://github.com/anthropics/anthropic-sdk-ruby))
> * Anthropic API key (Claude)
>
> ## Setting Up Your Environment
>
> First, create a new Ruby project:
>
> ```bash macOS/Linux theme={null}
> # Create project directory
> mkdir mcp-client
> cd mcp-client
>
> # Create a Gemfile
> bundle init
>
> # Add required dependencies
> bundle add anthropic dotenv mcp
>
> # Create our main file
> touch client.rb
> ```
>
> ```powershell Windows theme={null}
> # Create project directory
> mkdir mcp-client
> cd mcp-client
>
> # Create a Gemfile
> bundle init
>
> # Add required dependencies
> bundle add anthropic dotenv mcp
>
> # Create our main file
> new-item client.rb
> ```
>
> ## Setting Up Your API Key
>
> You'll need an Anthropic API key from the [Claude Console](https://platform.claude.com/keys/api-keys).
>
> Create a `.env` file to store it:
>
> ```bash theme={null}
> echo "ANTHROPIC_API_KEY=your-api-key-goes-here" > .env
> ```
>
> Add `.env` to your `.gitignore`:
>
> ```bash theme={null}
> echo ".env" >> .gitignore
> ```
>
> > [!WARNING]
> >
> > Make sure you keep your `ANTHROPIC_API_KEY` secure!
>
> ## Creating the Client
>
> ### Basic Client Structure
>
> First, let's set up our requires and create the basic client class:
>
> ```ruby theme={null}
> require "anthropic"
> require "dotenv/load"
> require "json"
> require "mcp"
>
> class MCPClient
>   ANTHROPIC_MODEL = "claude-haiku-5-5"
>   # The model thinks adaptively unless told otherwise, and max_tokens caps thinking
>   # plus the reply, so leave room for both.
>   MAX_TOKENS = 10000
>   MAX_TOOL_TURNS = 10
>
>   def initialize
>     @mcp_client = nil
>     @transport = nil
>     @anthropic_client = nil
>   end
>
>   # methods will go here
> end
> ```
>
> ### Server Connection Management
>
> Next, we'll implement the method to connect to an MCP server:
>
> ```ruby theme={null}
> def connect_to_server(server_script_path)
>   command = case File.extname(server_script_path)
>   when ".rb"
>     "ruby"
>   when ".py"
>     "python3"
>   when ".js"
>     "node"
>   else
>     raise ArgumentError, "Server script must be a .rb, .py, or .js file."
>   end
>
>   @transport = MCP::Client::Stdio.new(command: command, args: [server_script_path])
>   @mcp_client = MCP::Client.new(transport: @transport)
>   @mcp_client.connect
>
>   tool_names = @mcp_client.tools.map(&:name)
>   puts "\nConnected to server with tools: #{tool_names}"
> end
> ```
>
> ### Query Processing Logic
>
> Now let's add the core functionality for processing queries and handling tool calls. Each turn runs every tool Claude asks for, sends all of the results back in one message, and calls Claude again with the tools attached, until Claude answers without a tool call or `MAX_TOOL_TURNS` is reached:
>
> ```ruby theme={null}
> def process_query(query)
>   messages = [{ role: "user", content: query }]
>
>   available_tools = @mcp_client.tools.map do |tool|
>     { name: tool.name, description: tool.description, input_schema: tool.input_schema }
>   end
>
>   final_text = []
>
>   # Initial Claude API call with tools.
>   response = chat(messages, available_tools)
>
>   # Keep calling tools until Claude answers without one, up to a cap.
>   MAX_TOOL_TURNS.times do
>     tool_uses = []
>     response.content.each do |block|
>       case block
>       when Anthropic::Models::TextBlock
>         final_text << block.text
>       when Anthropic::Models::ToolUseBlock
>         tool_uses << block
>       end
>     end
>
>     return final_text.join("\n") if tool_uses.empty?
>
>     # Execute every tool call in this response and collect the results.
>     tool_results = tool_uses.map do |tool_use|
>       result = @mcp_client.call_tool(name: tool_use.name, arguments: tool_use.input)
>       final_text << "[Calling tool #{tool_use.name} with args #{tool_use.input.to_json}]"
>
>       is_error = result.dig("result", "isError") == true
>
>       # content is a list of block types, so forward only the text ones.
>       tool_result_content = result.dig("result", "content")
>       result_text = if tool_result_content.is_a?(Array)
>         tool_result_content.filter_map { |content_item| content_item["text"] }.join("\n")
>       else
>         tool_result_content.to_s
>       end
>
>       { type: "tool_result", tool_use_id: tool_use.id, content: result_text, is_error: is_error }
>     end
>
>     # Append the assistant's response and all tool results, in one user
>     # message, to the history. Every tool_use needs a matching tool_result.
>     messages << { role: "assistant", content: assistant_content(response) }
>     messages << { role: "user", content: tool_results }
>
>     response = chat(messages, available_tools)
>   end
>
>   # The turn cap was hit. Keep the last response's text. If it asked for
>   # more tools, say they were not run.
>   response.content.each do |block|
>     final_text << block.text if block.is_a?(Anthropic::Models::TextBlock)
>   end
>   if response.content.any?(Anthropic::Models::ToolUseBlock)
>     final_text << "[Stopped after #{MAX_TOOL_TURNS} tool-use turns]"
>   end
>   final_text.join("\n")
> end
> ```
>
> ### Interactive Chat Interface
>
> Now we'll add the chat loop and cleanup functionality, followed by the private helpers that `process_query` relies on:
>
> ```ruby theme={null}
> def chat_loop
>   puts <<~MESSAGE
>     MCP Client Started!
>     Type your queries or 'quit' to exit.
>   MESSAGE
>
>   loop do
>     print "\nQuery: "
>     line = $stdin.gets
>     break if line.nil?
>
>     query = line.chomp.strip
>     break if query.downcase == "quit"
>     next if query.empty?
>
>     begin
>       response = process_query(query)
>       puts "\n#{response}"
>     rescue => e
>       puts "\nError: #{e.message}"
>     end
>   end
> end
>
> def cleanup
>   @transport&.close
> end
>
> private
>
> # Convert a response's content blocks back into request parameters. Thinking
> # blocks must go back unchanged, signature included, or the API rejects the
> # follow-up request.
> def assistant_content(response)
>   response.content.filter_map do |block|
>     case block
>     when Anthropic::Models::TextBlock
>       { type: "text", text: block.text }
>     when Anthropic::Models::ToolUseBlock
>       { type: "tool_use", id: block.id, name: block.name, input: block.input }
>     when Anthropic::Models::ThinkingBlock
>       { type: "thinking", thinking: block.thinking, signature: block.signature }
>     when Anthropic::Models::RedactedThinkingBlock
>       { type: "redacted_thinking", data: block.data }
>     end
>   end
> end
>
> # Tools are passed on every call so Claude can keep calling them across turns.
> def chat(messages, tools)
>   anthropic_client.messages.create(
>     model: ANTHROPIC_MODEL,
>     max_tokens: MAX_TOKENS,
>     messages: messages,
>     tools: tools
>   )
> end
>
> def anthropic_client
>   @anthropic_client ||= Anthropic::Client.new(api_key: ENV["ANTHROPIC_API_KEY"])
> end
> ```
>
> ### Main Entry Point
>
> Finally, we'll add the main execution logic:
>
> ```ruby theme={null}
> if ARGV.empty?
>   puts "Usage: ruby client.rb <path_to_server_script>"
>   exit 1
> end
>
> client = MCPClient.new
>
> begin
>   client.connect_to_server(ARGV[0])
>
>   api_key = ENV["ANTHROPIC_API_KEY"]
>   if api_key.nil? || api_key.empty?
>     puts <<~MESSAGE
>       No ANTHROPIC_API_KEY found. To query these tools with Claude, set your API key:
>         export ANTHROPIC_API_KEY=your-api-key-here
>     MESSAGE
>     exit
>   end
>
>   client.chat_loop
> rescue => e
>   puts "Error: #{e.message}"
>   exit 1
> ensure
>   client.cleanup
> end
> ```
>
> You can find the complete `client.rb` file [here](https://github.com/modelcontextprotocol/quickstart-resources/blob/main/mcp-client-ruby/client.rb).
>
> ## Key Components Explained
>
> ### 1. Client Initialization
>
> * The `MCPClient` class initializes with nil references for lazy setup
> * The Anthropic client is lazily initialized via the `anthropic_client` method
> * Uses `dotenv` to load environment variables from `.env`
>
> ### 2. Server Connection
>
> * Supports Ruby, Python, and Node.js servers
> * Uses `File.extname` to determine the server script type
> * Uses `MCP::Client::Stdio` for stdio transport
> * Initializes the MCP client and lists available tools
>
> ### 3. Query Processing
>
> * Maps MCP tools to Anthropic tool format (`name`, `description`, `input_schema`)
> * Uses `Anthropic::Models::TextBlock` and `Anthropic::Models::ToolUseBlock` for pattern matching
> * Loops up to `MAX_TOOL_TURNS` times, running every tool call in each response
> * Executes tool calls via `@mcp_client.call_tool`
> * Extracts tool result content with `result.dig("result", "content")` and the error flag with `result.dig("result", "isError")`
> * Sends all of a turn's `tool_result` blocks in a single user message, each with its `tool_use_id` and `is_error`
> * Replays the assistant turn with `assistant_content`, which round-trips thinking blocks with their signatures intact
> * Uses the `chat` helper, which passes `tools` and `MAX_TOKENS` on every API call
>
> ### 4. Interactive Interface
>
> * Provides a simple command-line interface
> * Handles user input and displays responses
> * Skips empty queries
> * Includes basic error handling
>
> ### 5. Resource Management
>
> * Proper cleanup of the transport via `begin`...`ensure`
> * Top-level `rescue` for error handling
> * API key validation after server connection
>
> ## Running the Client
>
> To run your client with any MCP server:
>
> ```bash theme={null}
> bundle exec ruby client.rb path/to/server.rb # ruby server
> bundle exec ruby client.rb path/to/server.py # python server
> bundle exec ruby client.rb path/to/build/index.js # node server
> ```
>
> > [!NOTE]
> >
> > If you're continuing [the weather tutorial from the server quickstart](https://github.com/modelcontextprotocol/quickstart-resources/tree/main/weather-server-ruby), your command might look something like this: `bundle exec ruby client.rb /path/to/weather-server-ruby/weather.rb`
>
> The client will:
>
> 1. Connect to the specified server
> 2. List available tools
> 3. Start an interactive chat session where you can:
>    * Enter queries
>    * See tool executions
>    * Get responses from Claude
>
> ## How It Works
>
> When you submit a query:
>
> 1. The client gets the list of available tools from the server
> 2. Your query is sent to Claude along with tool descriptions
> 3. Claude decides which tools (if any) to use
> 4. The client executes every requested tool call through the server
> 5. The assistant turn and all tool results are sent back to Claude, with the tools attached again
> 6. Steps 3 to 5 repeat until Claude answers without a tool call or `MAX_TOOL_TURNS` is reached
> 7. Claude provides a natural language response
> 8. The response is displayed to you
>
> ## Best practices
>
> 1. **Error Handling**
>    * Wrap tool calls in `begin`...`rescue` blocks
>    * Check `isError` on each tool result and forward it as `is_error` rather than expecting a failing tool to raise
>    * Provide meaningful error messages
>    * Gracefully handle connection issues
> 2. **Resource Management**
>    * Always close the transport when done
>    * Use `begin`...`ensure` for proper cleanup
>    * Cap tool-use turns with `MAX_TOOL_TURNS` so one query cannot loop indefinitely
>    * Handle server disconnections
> 3. **Security**
>    * Store API keys securely in `.env`
>    * Validate server responses
>    * Be cautious with tool permissions
> 4. **Tool Names**
>    * Tool names can be validated according to the format specified [here](/specification/2026-07-28/server/tools#tool-names)
>    * If a tool name conforms to the specified format, it should not fail validation by an MCP client
>
> ## Troubleshooting
>
> ### Server Path Issues
>
> * Double-check the path to your server script is correct
> * Use the absolute path if the relative path isn't working
> * For Windows users, make sure to use forward slashes (/) or escaped backslashes (\\) in the path
> * Verify the server file has the correct extension (.py for Python, .js for Node.js, or .rb for Ruby)
>
> Example of correct path usage:
>
> ```bash theme={null}
> # Relative path
> bundle exec ruby client.rb ./server/weather.rb
>
> # Absolute path
> bundle exec ruby client.rb /Users/username/projects/mcp-server/weather.rb
>
> # Windows path (either format works)
> bundle exec ruby client.rb C:/projects/mcp-server/weather.rb
> bundle exec ruby client.rb C:\\projects\\mcp-server\\weather.rb
> ```
>
> ### Response Timing
>
> * The first response might take up to 30 seconds to return
> * This is normal and happens while:
>   * The server initializes
>   * Claude processes the query
>   * Tools are being executed
> * Subsequent responses are typically faster
> * Don't interrupt the process during this initial waiting period
>
> ### Common Error Messages
>
> If you see:
>
> * `Failed to spawn server process`: Ensure the command (`ruby`, `python3`, `node`) is available
> * `Server process has exited` or `Failed to write to server process`: Check your server path, and run the server command directly to see whether it starts
> * `Tool execution failed`: Verify the tool's required environment variables are set
> * `Anthropic::Errors::AuthenticationError`: Check your `.env` file has a valid `ANTHROPIC_API_KEY`
> * `[Stopped after 10 tool-use turns]`: Claude kept asking for tools, so the client stopped at `MAX_TOOL_TURNS` and returned the text collected so far

> [tab] Rust
>
> [You can find the complete code for this tutorial here.](https://github.com/modelcontextprotocol/quickstart-resources/tree/main/mcp-client-rust)
>
> ## System Requirements
>
> Before starting, ensure your system meets these requirements:
>
> * [Rust and Cargo](https://www.rust-lang.org/tools/install) 1.88 or newer
> * Anthropic API key (Claude)
> * A Python, Node.js, or executable MCP server to connect to
>
> ## Setting Up Your Environment
>
> First, create a new Rust project:
>
> ```bash theme={null}
> cargo new mcp-client-rust
> cd mcp-client-rust
> ```
>
> Replace the contents of `Cargo.toml` with the following:
>
> ```toml Cargo.toml theme={null}
> [package]
> name = "mcp-client-rust"
> version = "0.1.0"
> edition = "2024"
>
> [dependencies]
> anyhow = "1.0.104"
> jsonschema = "0.59"
> # Only the client half of rmcp is needed, over a child-process stdio transport.
> rmcp = { version = "3.4", features = [
>     "client",
>     "transport-io",
>     "transport-child-process",
> ], default-features = false }
> # The Messages API is called directly, which keeps the provider's content
> # blocks verbatim. That matters for signed thinking blocks; see request_model.
> reqwest = { version = "0.13", features = ["json"] }
> serde = { version = "1.0", features = ["derive"] }
> serde_json = "1.0.151"
> tokio = { version = "1.53", features = ["full"] }
> dotenvy = "0.15.7"
> ```
>
> The [`rmcp`](https://github.com/modelcontextprotocol/rust-sdk) crate provides the Rust MCP SDK and the child-process stdio transport. Only its client half is enabled. The client calls the [Messages API](https://docs.anthropic.com/en/api/messages) directly with [`reqwest`](https://docs.rs/reqwest). Calling the API directly keeps the content blocks of each reply verbatim, which matters when a reply contains a signed thinking block. The [`jsonschema`](https://docs.rs/jsonschema) crate validates structured tool results against the schema a tool declares.
>
> ## Setting Up Your API Key
>
> You'll need an Anthropic API key from the [Claude Console](https://platform.claude.com/keys/api-keys).
>
> Create a `.env` file to store it:
>
> ```bash theme={null}
> echo "ANTHROPIC_API_KEY=your-api-key-goes-here" > .env
> ```
>
> Add `.env` to your `.gitignore`:
>
> ```bash theme={null}
> echo ".env" >> .gitignore
> ```
>
> The client loads `.env` when the file exists. Exporting `ANTHROPIC_API_KEY` in the shell works as well.
>
> > [!WARNING]
> >
> > Make sure you keep your `ANTHROPIC_API_KEY` secure!
>
> ## Creating the Client
>
> Open `src/main.rs` and replace its contents as you work through the following sections.
>
> ### Imports and Client Structure
>
> First, add the imports and constants:
>
> ```rust theme={null}
> use anyhow::{Context, Result, bail};
> use jsonschema::Validator;
> use rmcp::model::{
>     CallToolRequestParams, CallToolResult, ClientCapabilities, ClientConfig, Implementation,
>     ProtocolVersion, Tool as McpTool,
> };
> use rmcp::service::{ClientLifecycleMode, ClientServiceExt, RoleClient, RunningService};
> use rmcp::transport::TokioChildProcess;
> use serde::{Deserialize, Serialize};
> use serde_json::{Value, json};
> use std::collections::HashMap;
> use std::time::Duration;
> use tokio::io::{self, AsyncBufReadExt, BufReader};
> use tokio::process::Command;
>
> const MODEL_ANTHROPIC: &str = "claude-haiku-5-5";
> /// The model may think before answering, and max_tokens caps thinking
> /// plus the reply, so leave room for both.
> const MAX_TOKENS: u32 = 10000;
> const MAX_TOOL_TURNS: usize = 10;
>
> const ANTHROPIC_API_BASE: &str = "https://api.anthropic.com";
> const ANTHROPIC_VERSION: &str = "2023-06-01";
> const REQUEST_TIMEOUT: Duration = Duration::from_secs(120);
> ```
>
> `MAX_TOKENS` caps the thinking and the reply together. `MAX_TOOL_TURNS` bounds how many rounds of tool calls one query may take. `REQUEST_TIMEOUT` applies to each request sent to the Messages API.
>
> Next, add the types for the Messages API and the client structure:
>
> ```rust theme={null}
> /// One turn of the conversation, as the Messages API takes it.
> ///
> /// `content` is a list of raw blocks rather than typed ones on purpose. An
> /// assistant turn is fed straight back on the next request, and Claude requires
> /// the blocks it sent to return unchanged -- a thinking block's `signature`
> /// included. Reserialising through a narrower type would drop whatever it does
> /// not model.
> #[derive(Serialize, Clone)]
> struct Message {
>     role: &'static str,
>     content: Vec<Value>,
> }
>
> impl Message {
>     fn user(content: Vec<Value>) -> Self {
>         Message {
>             role: "user",
>             content,
>         }
>     }
>
>     fn assistant(content: Vec<Value>) -> Self {
>         Message {
>             role: "assistant",
>             content,
>         }
>     }
> }
>
> /// A tool as the Messages API declares it, converted from an MCP tool.
> #[derive(Serialize, Clone)]
> struct ToolDefinition {
>     name: String,
>     #[serde(skip_serializing_if = "Option::is_none")]
>     description: Option<String>,
>     input_schema: Value,
> }
>
> #[derive(Serialize)]
> struct MessagesRequest<'a> {
>     model: &'a str,
>     max_tokens: u32,
>     messages: &'a [Message],
>     tools: &'a [ToolDefinition],
> }
>
> #[derive(Deserialize)]
> struct MessagesResponse {
>     content: Vec<Value>,
> }
>
> /// The `type` of a content block, when it has one.
> fn block_type(block: &Value) -> &str {
>     block
>         .get("type")
>         .and_then(Value::as_str)
>         .unwrap_or_default()
> }
>
> struct MCPClient {
>     http: reqwest::Client,
>     session: Option<RunningService<RoleClient, ClientConfig>>,
>     tools: Vec<ToolDefinition>,
>     /// Compiled `outputSchema` per tool name. rmcp does not validate results,
>     /// so this client does it with the `jsonschema` crate.
>     output_schemas: HashMap<String, Validator>,
> }
> ```
>
> `Message` holds the content blocks of one turn as raw `serde_json::Value`s. An assistant turn goes back to the API unchanged on the next request, with any thinking block and its `signature` intact. `ToolDefinition` is a tool as the Messages API declares it. `MCPClient` keeps the HTTP client, the active MCP session, the tools in Messages API form, and one compiled validator per tool that declares an `outputSchema`.
>
> ### Client Initialization
>
> Next, open the `impl MCPClient` block with the constructor. The methods in the following sections go inside this block, which closes after `cleanup`:
>
> ```rust theme={null}
> impl MCPClient {
>     fn new() -> Result<Self> {
>         Ok(MCPClient {
>             http: reqwest::Client::builder()
>                 .timeout(REQUEST_TIMEOUT)
>                 .build()
>                 .context("Failed to build HTTP client")?,
>             session: None,
>             tools: Vec::new(),
>             output_schemas: HashMap::new(),
>         })
>     }
> ```
>
> `new` builds a `reqwest::Client` with the request timeout. The API key is read later, when a request is sent, so connecting to a server and listing its tools works without one.
>
> ### Validating Structured Tool Output
>
> Add this method inside the `impl MCPClient` block:
>
> ```rust theme={null}
>     /// Check a result against its tool's declared `outputSchema`. Error results
>     /// are exempt: they carry a message, not data.
>     fn validate_tool_output(&self, name: &str, result: &CallToolResult) -> Result<()> {
>         let Some(validator) = self.output_schemas.get(name) else {
>             return Ok(());
>         };
>         if result.is_error.unwrap_or(false) {
>             return Ok(());
>         }
>         let Some(structured) = &result.structured_content else {
>             bail!("Tool {name} declares an output schema but returned no structured content");
>         };
>         if let Err(error) = validator.validate(structured) {
>             bail!("Structured content from tool {name} does not match its output schema: {error}");
>         }
>         Ok(())
>     }
> ```
>
> A tool may declare an `outputSchema`, and the specification asks clients to validate `structuredContent` against it. rmcp does not do this, so the client keeps a compiled `jsonschema::Validator` per tool and checks each successful result. A result with `is_error` set carries a message, so it is exempt. A tool that declares a schema and returns no structured content is reported as an error.
>
> ### Server Connection Management
>
> Add this method inside the `impl MCPClient` block:
>
> ```rust theme={null}
>     async fn connect_to_server(&mut self, server_args: &[String]) -> Result<()> {
>         if self.session.is_some() {
>             bail!("Client is already connected to a server");
>         }
>
>         let mut command = Command::new(&server_args[0]);
>         command.args(&server_args[1..]);
>
>         let process = TokioChildProcess::new(command)
>             .with_context(|| format!("Failed to spawn server process for {:?}", server_args))?;
>
>         // Without a ClientConfig the client would report rmcp's own crate name
>         // and version rather than its own.
>         let config = ClientConfig::new(
>             ClientCapabilities::default(),
>             Implementation::new("mcp-client-rust", "1.0.0"),
>         );
>
>         // `Auto` probes server/discover and falls back to the 2025-11-25
>         // initialize handshake, matching the Python and TypeScript clients.
>         // `serve` alone would only ever do the legacy handshake, under which a
>         // server cannot offer this era's features -- an array-rooted
>         // `outputSchema`, for one, which get_alerts uses.
>         let session = config
>             .serve_with_lifecycle(
>                 process,
>                 ClientLifecycleMode::Auto {
>                     preferred_versions: vec![ProtocolVersion::V_2026_07_28],
>                     legacy_version: Some(ProtocolVersion::V_2025_11_25),
>                 },
>             )
>             .await?;
>
>         let rmcp_tools = session
>             .list_all_tools()
>             .await
>             .context("Unable to list tools from server")?;
>
>         let tool_names: Vec<String> = rmcp_tools
>             .iter()
>             .map(|tool| tool.name.to_string())
>             .collect();
>
>         let protocol_version = session
>             .peer_info()
>             .map(|info| info.protocol_version.to_string())
>             .unwrap_or_else(|| "unknown".to_string());
>         println!("Connected over protocol {protocol_version} with tools: {tool_names:?}");
>
>         // An outputSchema root may be any JSON Schema, not just an object.
>         for tool in &rmcp_tools {
>             let Some(schema) = &tool.output_schema else {
>                 continue;
>             };
>             let schema = Value::Object(schema.as_ref().clone());
>             let validator = Validator::new(&schema).with_context(|| {
>                 format!("Failed to compile output schema of tool {}", tool.name)
>             })?;
>             self.output_schemas.insert(tool.name.to_string(), validator);
>         }
>
>         self.tools = convert_tools(&rmcp_tools);
>         self.session = Some(session);
>         Ok(())
>     }
> ```
>
> This method:
>
> 1. Starts the server as a child process using the command and arguments supplied on the command line
> 2. Names the client `mcp-client-rust` through a `ClientConfig`
> 3. Negotiates the protocol with `serve_with_lifecycle` and `ClientLifecycleMode::Auto`, which probes `server/discover` for `2026-07-28` and falls back to the `2025-11-25` `initialize` handshake
> 4. Lists all tools advertised by the server and prints the negotiated protocol version with the tool names
> 5. Compiles a validator from each tool's `outputSchema`
> 6. Converts the tools into the form used in model requests
>
> rmcp's `serve` method alone performs only the legacy handshake. The `Auto` mode makes the features of the current revision reachable, including an `outputSchema` whose root is an array.
>
> ### Query Processing Logic
>
> Now add the core query-processing method inside `impl MCPClient`:
>
> ```rust theme={null}
>     async fn process_query(&mut self, query: &str) -> Result<String> {
>         let session = self
>             .session
>             .as_ref()
>             .context("Client is not connected to any server")?;
>
>         let mut messages = vec![Message::user(vec![json!({"type": "text", "text": query})])];
>         let mut final_text = Vec::new();
>
>         // Initial Claude API call with tools
>         let mut content = self.request_model(&messages).await?;
>
>         // Keep calling tools until Claude answers without one, up to a cap.
>         for _ in 0..MAX_TOOL_TURNS {
>             let mut tool_uses = Vec::new();
>             for block in &content {
>                 match block_type(block) {
>                     "text" => {
>                         if let Some(text) = block.get("text").and_then(Value::as_str) {
>                             final_text.push(text.to_string());
>                         }
>                     }
>                     "tool_use" => tool_uses.push(block.clone()),
>                     _ => {}
>                 }
>             }
>
>             if tool_uses.is_empty() {
>                 return Ok(final_text.join("\n"));
>             }
>
>             // Execute every tool call in this response and collect the results
>             let mut tool_results = Vec::new();
>             for tool_use in &tool_uses {
>                 let name = tool_use
>                     .get("name")
>                     .and_then(Value::as_str)
>                     .context("tool_use block has no name")?;
>                 let id = tool_use
>                     .get("id")
>                     .and_then(Value::as_str)
>                     .context("tool_use block has no id")?;
>                 let input = tool_use.get("input").cloned().unwrap_or(json!({}));
>
>                 // Add information about the tool call to final text
>                 final_text.push(format!("[Calling tool {name} with args {input}]"));
>
>                 // Query the MCP server
>                 let mut params = CallToolRequestParams::new(name.to_string());
>                 if let Some(arguments) = input.as_object().cloned() {
>                     params = params.with_arguments(arguments);
>                 }
>                 let tool_result = match session.call_tool(params).await {
>                     Ok(result) => result,
>                     // A rejected call is the model's mistake to correct, so it
>                     // goes back as a failed tool_result rather than ending the
>                     // query. Every tool_use still needs a matching result.
>                     Err(error) => {
>                         final_text.push(format!("[{name} failed: {error}]"));
>                         tool_results.push(json!({
>                             "type": "tool_result",
>                             "tool_use_id": id,
>                             "content": format!("Tool call {name} failed: {error}"),
>                             "is_error": true,
>                         }));
>                         continue;
>                     }
>                 };
>
>                 self.validate_tool_output(name, &tool_result)?;
>
>                 // structured_content is data the application can use directly.
>                 if let Some(Value::Array(items)) = &tool_result.structured_content {
>                     final_text.push(format!("[{name} returned {} items]", items.len()));
>                 }
>
>                 // content is a list of block types; forward only the text ones.
>                 let mut payload = tool_result
>                     .content
>                     .iter()
>                     .filter_map(|block| block.as_text().map(|text| text.text.as_str()))
>                     .collect::<Vec<_>>()
>                     .join("\n");
>
>                 // A structured result SHOULD also carry serialized JSON in a text
>                 // block, but only SHOULD, so fall back to serializing it rather
>                 // than sending the model an empty result.
>                 if payload.is_empty() {
>                     if let Some(structured) = &tool_result.structured_content {
>                         payload = structured.to_string();
>                     }
>                 }
>
>                 tool_results.push(json!({
>                     "type": "tool_result",
>                     "tool_use_id": id,
>                     "content": payload,
>                     "is_error": tool_result.is_error.unwrap_or(false),
>                 }));
>             }
>
>             // Append the assistant's response and all tool results, in one user
>             // message, to the history. Every tool_use needs a matching
>             // tool_result, and the assistant's blocks go back as they arrived.
>             messages.push(Message::assistant(content));
>             messages.push(Message::user(tool_results));
>
>             content = self.request_model(&messages).await?;
>         }
>
>         // The turn cap was hit. Keep the last response's text. If it asked for
>         // more tools, say they were not run.
>         let mut wants_tools = false;
>         for block in &content {
>             match block_type(block) {
>                 "text" => {
>                     if let Some(text) = block.get("text").and_then(Value::as_str) {
>                         final_text.push(text.to_string());
>                     }
>                 }
>                 "tool_use" => wants_tools = true,
>                 _ => {}
>             }
>         }
>         if wants_tools {
>             final_text.push(format!("[Stopped after {MAX_TOOL_TURNS} tool-use turns]"));
>         }
>
>         Ok(final_text.join("\n"))
>     }
> ```
>
> The method sends the user's query to Claude with the server's tools and then loops. Each pass collects the text blocks of the reply and gathers its `tool_use` blocks. When a reply contains no tool use, the collected text is returned. Otherwise the client calls each requested tool through the MCP session and builds one `tool_result` block per `tool_use`. A call the server rejects goes back with `is_error` set, so Claude can read the message and try something else. A successful result is checked against its output schema. Its text blocks are joined and forwarded to Claude, and when it has no text blocks the serialized `structured_content` is sent in their place. When `structured_content` is an array, the client prints the item count as an example of using structured data directly. The assistant's blocks are appended to the history exactly as they arrived, followed by one user message holding all tool results, and the next request is sent. The loop stops after `MAX_TOOL_TURNS` rounds. At that point the last reply's text is kept, and a note is added when Claude asked for more tools.
>
> ### Sending Model Requests
>
> Add this helper method inside `impl MCPClient`:
>
> ```rust theme={null}
>     /// Call Claude with the current history and return the content blocks of
>     /// its reply, untouched. Tools are passed on every call so Claude can keep
>     /// calling them across turns.
>     async fn request_model(&self, messages: &[Message]) -> Result<Vec<Value>> {
>         let api_key = std::env::var("ANTHROPIC_API_KEY").context("ANTHROPIC_API_KEY is not set")?;
>         // The base URL is configurable so the client can point at a local stand-in.
>         let base_url =
>             std::env::var("ANTHROPIC_BASE_URL").unwrap_or_else(|_| ANTHROPIC_API_BASE.to_string());
>
>         let request = MessagesRequest {
>             model: MODEL_ANTHROPIC,
>             max_tokens: MAX_TOKENS,
>             messages,
>             tools: &self.tools,
>         };
>
>         let response = self
>             .http
>             .post(format!("{}/v1/messages", base_url.trim_end_matches('/')))
>             .header("x-api-key", api_key)
>             .header("anthropic-version", ANTHROPIC_VERSION)
>             .json(&request)
>             .send()
>             .await
>             .context("Anthropic request failed")?;
>
>         let status = response.status();
>         let body = response
>             .text()
>             .await
>             .context("Unable to read the Anthropic response")?;
>         if !status.is_success() {
>             bail!("Anthropic request failed with {status}: {body}");
>         }
>
>         let parsed: MessagesResponse =
>             serde_json::from_str(&body).context("Unable to parse the Anthropic response")?;
>         Ok(parsed.content)
>     }
> ```
>
> `request_model` reads `ANTHROPIC_API_KEY` on each call and posts the history to `/v1/messages` with the `x-api-key` and `anthropic-version` headers. `ANTHROPIC_BASE_URL` overrides the endpoint, which allows pointing the client at a local stand-in. Tools are sent on every request so Claude can keep calling them across turns. A non-success status becomes an error that includes the response body. The reply's content blocks are returned untouched.
>
> ### Interactive Chat Interface
>
> Add the interactive terminal loop inside `impl MCPClient`:
>
> ```rust theme={null}
>     async fn chat_loop(&mut self) -> Result<()> {
>         println!("\nMCP Client Started!");
>         println!("Type your queries or 'quit' to exit.");
>
>         let mut stdin = BufReader::new(io::stdin());
>         let mut input = String::new();
>
>         loop {
>             print!("\nQuery: ");
>             std::io::Write::flush(&mut std::io::stdout())?;
>
>             input.clear();
>             if stdin.read_line(&mut input).await? == 0 {
>                 break; // EOF
>             }
>
>             let query = input.trim();
>             if query.eq_ignore_ascii_case("quit") {
>                 break;
>             }
>             if query.is_empty() {
>                 continue;
>             }
>
>             match self.process_query(query).await {
>                 Ok(response) => println!("\n{}", response),
>                 Err(err) => println!("\nError: {:#}", err),
>             }
>         }
>
>         Ok(())
>     }
> ```
>
> The loop accepts queries until the user types `quit` or closes standard input. Query errors are printed without terminating the client. The `{:#}` format prints the whole `anyhow` context chain on one line.
>
> ### Cleanup
>
> Add this method inside `impl MCPClient` to stop the MCP session and child process. The closing brace ends the `impl MCPClient` block:
>
> ```rust theme={null}
>     async fn cleanup(&mut self) -> Result<()> {
>         if let Some(session) = self.session.take() {
>             let _ = session.cancel().await;
>         }
>         Ok(())
>     }
> }
> ```
>
> ### Main Entry Point
>
> Next, add the asynchronous entry point outside the `impl MCPClient` block:
>
> ```rust theme={null}
> #[tokio::main]
> async fn main() -> Result<()> {
>     // .env is optional; the key may come from the environment instead.
>     let _ = dotenvy::dotenv();
>
>     let mut args = std::env::args();
>     let _ = args.next();
>     let server_args: Vec<String> = args.collect();
>
>     if server_args.is_empty() {
>         eprintln!("Usage: cargo run -- <server_script_or_binary> [args...]");
>         std::process::exit(1);
>     }
>
>     let mut client = MCPClient::new()?;
>
>     let result = async {
>         client.connect_to_server(&server_args).await?;
>
>         // Connecting and listing tools needs no credentials; querying them
>         // does. Matching the Python and TypeScript clients, report and exit
>         // rather than failing, so the connection itself can be exercised
>         // without a key.
>         // Empty counts as unset, as it does in the other clients: `KEY= cmd`
>         // is how the smoke test forces this path.
>         if std::env::var("ANTHROPIC_API_KEY").map_or(true, |key| key.is_empty()) {
>             println!(
>                 "\nNo ANTHROPIC_API_KEY found. To query these tools with Claude, set your API key:"
>             );
>             println!("  export ANTHROPIC_API_KEY=your-api-key-here");
>             return Ok(());
>         }
>
>         client.chat_loop().await
>     }
>     .await;
>
>     let cleanup_result = client.cleanup().await;
>
>     result?;
>     cleanup_result?;
>
>     Ok(())
> }
> ```
>
> The entry point loads `.env` when the file exists, treats all remaining command-line arguments as the server command, connects the client, and ensures cleanup runs before exiting. When `ANTHROPIC_API_KEY` is unset or empty, the client prints how to set the key and exits after listing the server's tools. This exercises the MCP connection without credentials.
>
> ### Describing Tools to the Model
>
> Finally, add this function outside the `impl MCPClient` block:
>
> ```rust theme={null}
> fn convert_tools(tools: &[McpTool]) -> Vec<ToolDefinition> {
>     tools
>         .iter()
>         .map(|tool| ToolDefinition {
>             name: tool.name.to_string(),
>             description: tool.description.as_deref().map(str::to_string),
>             input_schema: Value::Object(tool.input_schema.as_ref().clone()),
>         })
>         .collect()
> }
> ```
>
> MCP and the Messages API describe tools with the same information in different Rust types. `convert_tools` copies each MCP tool's name, description, and input schema into a `ToolDefinition`, which serializes to the shape the `tools` parameter expects. The description is omitted when a tool has none.
>
> ### Verify the Complete File
>
> Before running the client, confirm the items in `src/main.rs` are placed at the correct scope:
>
> * `new`, `validate_tool_output`, `connect_to_server`, `process_query`, `request_model`, `chat_loop`, and `cleanup` are methods inside the single `impl MCPClient` block, which opens in Client Initialization and closes after `cleanup`.
> * `user` and `assistant` are methods inside the `impl Message` block.
> * `block_type`, `main`, and `convert_tools` are functions outside both `impl` blocks.
>
> Rust does not require these items to appear in a particular order, but methods and free functions must be placed in the correct scope. Compare your file with the [complete `src/main.rs` example](https://github.com/modelcontextprotocol/quickstart-resources/blob/main/mcp-client-rust/src/main.rs), then check that it compiles:
>
> ```bash theme={null}
> cargo fmt --check
> cargo check
> ```
>
> ## Running the Client
>
> Use `cargo run --` followed by the command you would normally use to start the MCP server:
>
> ```bash theme={null}
> # Python server
> cargo run -- python path/to/server.py
>
> # Node.js server
> cargo run -- node path/to/build/index.js
>
> # Executable server
> cargo run -- path/to/server-binary
> ```
>
> Running bare `cargo run` without a server command prints the usage message and exits.
>
> > [!NOTE]
> >
> > If you're continuing [the weather tutorial from the server quickstart](https://github.com/modelcontextprotocol/quickstart-resources/tree/main/weather-server-rust), build the server first and then run a command similar to: `cargo run -- ../weather-server-rust/target/debug/weather`
>
> The client will:
>
> 1. Start and connect to the specified MCP server
> 2. Print the negotiated protocol version and the tools available from that server
> 3. Start an interactive chat session where you can:
>    * Enter queries
>    * See tool executions
>    * Get responses from Claude
>
> Connecting to the weather server prints a line like:
>
> ```text theme={null}
> Connected over protocol 2026-07-28 with tools: ["get_alerts", "get_forecast"]
> ```
>
> Without an `ANTHROPIC_API_KEY`, the client stops after this line and prints how to set the key.
>
> ## How It Works
>
> When the user submits a query:
>
> 1. The client sends the query and the server's tool definitions to Claude
> 2. Claude decides which tools, if any, to use
> 3. The client executes every requested tool through the MCP session and validates structured results against their output schemas
> 4. Tool results, including failures marked with `is_error`, are sent back to Claude together with Claude's own blocks, unchanged
> 5. Steps 2 through 4 repeat until Claude answers without a tool call or `MAX_TOOL_TURNS` is reached
> 6. The collected text is displayed in the terminal
>
> ## Best Practices
>
> 1. **Error Handling**
>    * Add context to errors at process, MCP, and model API boundaries
>    * Send a rejected tool call back to Claude as a `tool_result` with `is_error` set, so every `tool_use` gets an answer
>    * Report individual query errors without terminating the interactive session
> 2. **Conversation History**
>    * Feed assistant blocks back exactly as they arrived, thinking blocks and their signatures included
>    * Pass the tool list on every request so Claude can keep calling tools across turns
>    * Cap the number of tool turns per query
> 3. **Resource Management**
>    * Always cancel the MCP session during cleanup
>    * Ensure cleanup runs even when connection or chat-loop operations fail
>    * Avoid starting a second server while a session is active
> 4. **Security**
>    * Store API keys securely in `.env` or the environment
>    * Validate structured tool results against their declared output schemas
>    * Connect only to trusted servers and executable commands
>
> ## Troubleshooting
>
> ### Server Command Issues
>
> The arguments after `cargo run --` must form a complete command. Interpreted server scripts need their runtime:
>
> ```bash theme={null}
> # Correct
> cargo run -- python ./server/weather.py
> cargo run -- node ./server/build/index.js
>
> # Incorrect: a Python script is not necessarily executable by itself
> cargo run -- ./server/weather.py
> ```
>
> If a command cannot be found, use its absolute path or verify it is available in your `PATH`.
>
> ### Environment File Issues
>
> The `.env` file is optional. When it is missing, the client reads `ANTHROPIC_API_KEY` from the environment. When the key is unset or empty, the client connects, prints the server's tools, and exits with instructions for setting the key. Export the key, or create a `.env` in the directory where the client runs that contains:
>
> ```text theme={null}
> ANTHROPIC_API_KEY=your-api-key-goes-here
> ```
>
> ### Tool and Response Errors
>
> * `Unable to list tools from server`: Verify the server starts successfully and communicates over stdio
> * `[... failed: ...]` in the output: The server rejected the tool call. The message also goes to Claude as a failed `tool_result`, so Claude may retry with different arguments
> * `Tool ... declares an output schema but returned no structured content` or `Structured content from tool ... does not match its output schema`: The server's result does not satisfy its own `outputSchema`
> * `Anthropic request failed with ...`: The response body follows the status and names the cause, such as an invalid key or insufficient credits
> * `[Stopped after 10 tool-use turns]`: The query reached `MAX_TOOL_TURNS`. Raise the constant for workflows that need more rounds

> [tab] Java
>
> > [!NOTE]
> >
> > This client uses MCP protocol version 2025-11-25, as supported by the latest stable release of the Java SDK. It connects to servers that accept that version, but not to servers that accept only 2026-07-28. See [backward compatibility](/specification/2026-07-28/basic/versioning#backward-compatibility-with-initialization-based-versions).
>
> > [!NOTE]
> >
> > This is a quickstart demo based on Spring AI MCP auto-configuration and boot starters.
> > To learn how to create sync and async MCP Clients manually, consult the [Java SDK Client](https://java.sdk.modelcontextprotocol.io/) documentation.
>
> This example demonstrates how to build an interactive chatbot that combines Spring AI's Model Context Protocol (MCP) with the [Brave Search MCP Server](https://github.com/modelcontextprotocol/servers-archived/tree/main/src/brave-search). The application creates a conversational interface powered by Anthropic's Claude AI model that can perform internet searches through Brave Search, enabling natural language interactions with real-time web data.
> [You can find the complete code for this tutorial here.](https://github.com/spring-projects/spring-ai-examples/tree/main/model-context-protocol/web-search/brave-chatbot)
>
> ## System Requirements
>
> Before starting, ensure your system meets these requirements:
>
> * Java 17 or higher
> * Maven 3.6+
> * npm
> * Anthropic API key (Claude)
> * Brave Search API key
>
> ## Setting Up Your Environment
>
> 1. Install [npm](https://docs.npmjs.com/downloading-and-installing-node-js-and-npm), which includes `npx`.
>
> 2. Clone the repository:
>
>    ```bash theme={null}
>    git clone https://github.com/spring-projects/spring-ai-examples.git
>    cd spring-ai-examples/model-context-protocol/web-search/brave-chatbot
>    ```
>
> 3. Set up your API keys:
>
>    ```bash theme={null}
>    export ANTHROPIC_API_KEY='your-anthropic-api-key-here'
>    export BRAVE_API_KEY='your-brave-api-key-here'
>    ```
>
> 4. Build the application:
>
>    ```bash theme={null}
>    ./mvnw clean install
>    ```
>
> 5. Run the application using Maven:
>    ```bash theme={null}
>    ./mvnw spring-boot:run
>    ```
>
> > [!WARNING]
> >
> > Make sure you keep your `ANTHROPIC_API_KEY` and `BRAVE_API_KEY` keys secure!
>
> ## How it Works
>
> The application integrates Spring AI with the Brave Search MCP server through several components:
>
> ### MCP Client Configuration
>
> 1. Required dependencies in pom.xml:
>
> ```xml theme={null}
> <dependency>
>     <groupId>org.springframework.ai</groupId>
>     <artifactId>spring-ai-starter-mcp-client</artifactId>
> </dependency>
> <dependency>
>     <groupId>org.springframework.ai</groupId>
>     <artifactId>spring-ai-starter-model-anthropic</artifactId>
> </dependency>
> ```
>
> 2. Application properties (application.yml):
>
> ```yml theme={null}
> spring:
>   ai:
>     mcp:
>       client:
>         enabled: true
>         name: brave-search-client
>         version: 1.0.0
>         type: SYNC
>         request-timeout: 20s
>         stdio:
>           servers-configuration: classpath:/mcp-servers-config.json
>         toolcallback:
>           enabled: true
>     anthropic:
>       api-key: ${ANTHROPIC_API_KEY}
> ```
>
> This activates the `spring-ai-starter-mcp-client` to create one or more `McpClient`s based on the provided server configuration.
> The `spring.ai.mcp.client.toolcallback.enabled=true` property enables the tool callback mechanism, that automatically registers all MCP tool as spring ai tools.
> It is enabled by default.
>
> 3. MCP Server Configuration (`mcp-servers-config.json`):
>
> ```json theme={null}
> {
>   "mcpServers": {
>     "brave-search": {
>       "command": "npx",
>       "args": ["-y", "@modelcontextprotocol/server-brave-search@0.6.2"],
>       "env": {
>         "BRAVE_API_KEY": "<PUT YOUR BRAVE API KEY>"
>       }
>     }
>   }
> }
> ```
>
> ### Chat Implementation
>
> The chatbot is implemented using Spring AI's ChatClient with MCP tool integration:
>
> ```java theme={null}
> var chatClient = chatClientBuilder
>     .defaultSystem("You are useful assistant, expert in AI and Java.")
>     .defaultTools(SyncMcpToolCallbackProvider.builder().mcpClients(mcpSyncClients).build())
>     .defaultAdvisors(MessageChatMemoryAdvisor.builder(MessageWindowChatMemory.builder().build()).build())
>     .build();
> ```
>
> Key features:
>
> * Uses Claude AI model for natural language understanding
> * Integrates Brave Search through MCP for real-time web search capabilities
> * Maintains conversation memory using MessageWindowChatMemory
> * Runs as an interactive command-line application
>
> ### Build and run
>
> ```bash theme={null}
> ./mvnw clean install
> java -jar ./target/ai-mcp-brave-chatbot-0.0.1-SNAPSHOT.jar
> ```
>
> or
>
> ```bash theme={null}
> ./mvnw spring-boot:run
> ```
>
> The application will start an interactive chat session where you can ask questions. The chatbot will use Brave Search when it needs to find information from the internet to answer your queries.
>
> The chatbot can:
>
> * Answer questions using its built-in knowledge
> * Perform web searches when needed using Brave Search
> * Remember context from previous messages in the conversation
> * Combine information from multiple sources to provide comprehensive answers
>
> ### Advanced Configuration
>
> The MCP client supports additional configuration options:
>
> * Client customization through `McpClientCustomizer<McpClient.SyncSpec>` or `McpClientCustomizer<McpClient.AsyncSpec>` beans
> * Multiple clients with multiple transport types: `STDIO` and Streamable HTTP
> * Integration with Spring AI's tool execution framework
> * Automatic client initialization and lifecycle management
>
> To connect to a remote MCP server over Streamable HTTP, configure a connection URL:
>
> ```properties theme={null}
> spring.ai.mcp.client.streamable-http.connections.server1.url=http://localhost:8080
> ```
>
> For WebFlux-based applications, you can use the WebFlux starter instead:
>
> ```xml theme={null}
> <dependency>
>     <groupId>org.springframework.ai</groupId>
>     <artifactId>spring-ai-starter-mcp-client-webflux</artifactId>
> </dependency>
> ```
>
> This provides similar functionality but uses a WebFlux-based Streamable HTTP transport implementation, recommended for production deployments.

> [tab] Kotlin
>
> > [!NOTE]
> >
> > This client uses MCP protocol version 2025-11-25, as supported by the latest stable release of the Kotlin SDK. It connects to servers that accept that version, but not to servers that accept only 2026-07-28. See [backward compatibility](/specification/2026-07-28/basic/versioning#backward-compatibility-with-initialization-based-versions).
>
> [You can find the complete code for this tutorial here.](https://github.com/modelcontextprotocol/kotlin-sdk/tree/main/samples/kotlin-mcp-client)
>
> ## System Requirements
>
> Before starting, ensure your system meets these requirements:
>
> * JDK 17 or higher
> * Anthropic API key (Claude)
>
> ## Setting up your environment
>
> First, let's install `java` and `gradle` if you haven't already.
> You can download `java` from [official Oracle JDK website](https://www.oracle.com/java/technologies/downloads/).
> Verify your `java` installation:
>
> ```bash theme={null}
> java --version
> ```
>
> Now, let's create and set up your project:
>
> ```bash macOS/Linux theme={null}
> # Create a new directory for our project
> mkdir kotlin-mcp-client
> cd kotlin-mcp-client
>
> # Initialize a new kotlin project
> gradle init
> ```
>
> ```powershell Windows theme={null}
> # Create a new directory for our project
> md kotlin-mcp-client
> cd kotlin-mcp-client
> # Initialize a new kotlin project
> gradle init
> ```
>
> After running `gradle init`, select **Application** as the project type, **Kotlin** as the programming language.
>
> Alternatively, you can create a Kotlin application using the [IntelliJ IDEA project wizard](https://kotlinlang.org/docs/jvm-get-started.html).
>
> After creating the project, replace the contents of your `build.gradle.kts` with:
>
> ```kotlin build.gradle.kts theme={null}
> // Check latest versions at https://github.com/modelcontextprotocol/kotlin-sdk/releases
> val mcpVersion = "0.16.0"
> val ktorVersion = "3.2.3"
> val anthropicVersion = "2.15.0"
> val slf4jVersion = "2.0.17"
>
> plugins {
>     kotlin("jvm") version "2.3.20"
>     id("com.gradleup.shadow") version "8.3.9"
>     application
> }
>
> version = "0.1.0"
>
> repositories {
>     mavenCentral()
> }
>
> application {
>     mainClass.set("MainKt")
> }
>
> dependencies {
>     implementation("io.modelcontextprotocol:kotlin-sdk:$mcpVersion")
>     implementation("io.ktor:ktor-client-cio:$ktorVersion")
>     implementation("com.anthropic:anthropic-java:$anthropicVersion")
>     implementation("org.slf4j:slf4j-simple:$slf4jVersion")
> }
> ```
>
> Verify that everything is set up correctly:
>
> ```bash theme={null}
> ./gradlew build
> ```
>
> ## Setting up your API key
>
> You'll need an Anthropic API key from the [Claude Console](https://platform.claude.com/keys/api-keys).
>
> Set up your API key:
>
> ```bash theme={null}
> export ANTHROPIC_API_KEY='your-anthropic-api-key-here'
> ```
>
> > [!WARNING]
> >
> > Make sure you keep your `ANTHROPIC_API_KEY` secure!
>
> ## Creating the Client
>
> ### Basic Client Structure
>
> First, let's create the basic client class:
>
> ```kotlin theme={null}
> private const val MODEL = "claude-haiku-5-5"
> // The model thinks adaptively unless told otherwise, and max_tokens caps thinking
> // plus the reply, so leave room for both.
> private const val MAX_TOKENS = 10_000L
> private const val MAX_TOOL_TURNS = 10
>
> class MCPClient(apiKey: String) : AutoCloseable {
>     private val anthropic = AnthropicOkHttpClient.builder()
>         .apiKey(apiKey)
>         .build()
>
>   private val mcp: Client = Client(
>         clientInfo = Implementation(name = "mcp-client-cli", version = "1.0.0")
>   )
>     private var serverProcess: Process? = null
>     private lateinit var tools: List<ToolUnion>
>
>     // methods will go here
>
>     override fun close() {
>         runBlocking {
>             mcp.close()
>         }
>         serverProcess?.destroy()
>         anthropic.close()
>     }
> }
> ```
>
> ### Server connection management
>
> Next, we'll implement the method to connect to an MCP server:
>
> ```kotlin theme={null}
> suspend fun connectToServer(serverScriptPath: String) {
>     val command = buildList {
>         when (serverScriptPath.substringAfterLast(".")) {
>             "js" -> add("node")
>             "py" -> add(if (System.getProperty("os.name").lowercase().contains("win")) "python" else "python3")
>             "jar" -> addAll(listOf("java", "-jar"))
>             else -> throw IllegalArgumentException("Server script must be a .js, .py or .jar file")
>         }
>         add(serverScriptPath)
>     }
>
>     val process = ProcessBuilder(command).start()
>     serverProcess = process
>
>     val transport = StdioClientTransport(
>         input = process.inputStream.asSource().buffered(),
>         output = process.outputStream.asSink().buffered(),
>     )
>
>     mcp.connect(transport)
>
>     val toolsResult = mcp.listTools()
>     tools = toolsResult.tools.map { tool ->
>         ToolUnion.ofTool(
>             Tool.builder()
>                 .name(tool.name)
>                 .description(tool.description ?: "")
>                 .inputSchema(
>                     Tool.InputSchema.builder()
>                         .type(JsonValue.from(tool.inputSchema.type))
>                         .properties(tool.inputSchema.properties?.toJsonValue() ?: EmptyJsonObject.toJsonValue())
>                         .putAdditionalProperty("required", JsonValue.from(tool.inputSchema.required))
>                         .build(),
>                 )
>                 .build(),
>         )
>     }
>     println("Connected to server with tools: ${tools.joinToString(", ") { it.tool().get().name() }}")
> }
> ```
>
> > [accordion] JsonObject.toJsonValue() helper
> >
> > This helper converts a kotlinx.serialization `JsonObject` to an Anthropic SDK `JsonValue` using Jackson:
> >
> > ```kotlin theme={null}
> > private fun JsonObject.toJsonValue(): JsonValue {
> >     val mapper = ObjectMapper()
> >     val node = mapper.readTree(this.toString())
> >     return JsonValue.fromJsonNode(node)
> > }
> > ```
>
> ### Query processing logic
>
> Now let's add the core functionality for processing queries and handling tool calls. Claude can request several tools in one turn and can request more after reading their results, so the client runs a loop: it executes every requested tool, sends all of the results back in one message, and repeats until Claude answers without tool calls or `MAX_TOOL_TURNS` is reached:
>
> ```kotlin theme={null}
> suspend fun processQuery(query: String): String {
>     val messages = mutableListOf(
>         MessageParam.builder()
>             .role(MessageParam.Role.USER)
>             .content(query)
>             .build(),
>     )
>
>     var response = anthropic.messages().create(
>         MessageCreateParams.builder()
>             .model(MODEL)
>             .maxTokens(MAX_TOKENS)
>             .messages(messages)
>             .tools(tools)
>             .build(),
>     )
>
>     val finalText = mutableListOf<String>()
>
>     repeat(MAX_TOOL_TURNS) {
>         val toolUses = mutableListOf<ToolUseBlock>()
>         response.content().forEach { block ->
>             when {
>                 block.isText() -> finalText.add(block.text().get().text())
>                 block.isToolUse() -> toolUses.add(block.toolUse().get())
>             }
>         }
>
>         if (toolUses.isEmpty()) return finalText.joinToString("\n")
>
>         val toolResults = toolUses.map { toolUse ->
>             val toolArgs = toolUse._input().convert(object : TypeReference<Map<String, JsonValue>>() {})
>             finalText.add("[Calling tool ${toolUse.name()} with args $toolArgs]")
>
>             val result = mcp.callTool(
>                 name = toolUse.name(),
>                 arguments = toolArgs ?: emptyMap(),
>             )
>
>             // content is a list of block types, so forward only the text ones. MCP
>             // and Anthropic block shapes differ, so other kinds need converting.
>             ContentBlockParam.ofToolResult(
>                 ToolResultBlockParam.builder()
>                     .toolUseId(toolUse.id())
>                     .content(result.content.filterIsInstance<TextContent>().joinToString("\n") { it.text })
>                     .apply { if (result.isError == true) isError(true) }
>                     .build(),
>             )
>         }
>
>         // Replay the full assistant turn, tool_use blocks included, then send
>         // every tool result of this turn in one user message.
>         messages.add(
>             MessageParam.builder()
>                 .role(MessageParam.Role.ASSISTANT)
>                 .contentOfBlockParams(response.content().map { it.toParam() })
>                 .build(),
>         )
>         messages.add(
>             MessageParam.builder()
>                 .role(MessageParam.Role.USER)
>                 .contentOfBlockParams(toolResults)
>                 .build(),
>         )
>
>         response = anthropic.messages().create(
>             MessageCreateParams.builder()
>                 .model(MODEL)
>                 .maxTokens(MAX_TOKENS)
>                 .messages(messages)
>                 .tools(tools)
>                 .build(),
>         )
>     }
>
>     // The turn cap was hit. Keep the last response's text. If it asked for
>     // more tools, say they were not run.
>     var wantsTools = false
>     response.content().forEach { block ->
>         when {
>             block.isText() -> finalText.add(block.text().get().text())
>             block.isToolUse() -> wantsTools = true
>         }
>     }
>     if (wantsTools) finalText.add("[Stopped after $MAX_TOOL_TURNS tool-use turns]")
>
>     return finalText.joinToString("\n")
> }
> ```
>
> `callTool` returns a `CallToolResult`. Its `content` is a list of blocks, which is why the code narrows to `TextContent` before reading `.text`. A tool that fails does not throw here: it answers with `isError` set, and passing that flag on through `ToolResultBlockParam` lets Claude read the message and try something else. Every tool result carries the `id` of the `tool_use` block it answers, and the assistant turn goes back exactly as returned, so the conversation stays valid for the next call.
>
> ### Interactive chat
>
> We'll add the chat loop:
>
> ```kotlin theme={null}
> suspend fun chatLoop() {
>     println("\nMCP Client Started!")
>     println("Type your queries or 'quit' to exit.")
>
>     while (true) {
>         print("\nQuery: ")
>         val message = readlnOrNull() ?: break
>         if (message.trim().lowercase() == "quit") break
>
>         try {
>             val response = processQuery(message)
>             println("\n$response")
>         } catch (e: Exception) {
>             println("\nError: ${e.message}")
>         }
>     }
> }
> ```
>
> ### Main entry point
>
> Finally, we'll add the main execution function:
>
> ```kotlin theme={null}
> fun main(args: Array<String>) = runBlocking {
>     require(args.isNotEmpty()) { "Usage: java -jar <path> <path_to_server_script>" }
>
>     val apiKey = System.getenv("ANTHROPIC_API_KEY")
>     require(!apiKey.isNullOrBlank()) { "ANTHROPIC_API_KEY environment variable is not set" }
>
>     val client = MCPClient(apiKey)
>     client.use {
>         client.connectToServer(args.first())
>         client.chatLoop()
>     }
> }
> ```
>
> ## Running the client
>
> To run your client with any MCP server:
>
> ```bash theme={null}
> ./gradlew build
>
> # Run the client
> java -jar build/libs/kotlin-mcp-client-0.1.0-all.jar path/to/server.jar # JVM server
> java -jar build/libs/kotlin-mcp-client-0.1.0-all.jar path/to/server.py  # Python server
> java -jar build/libs/kotlin-mcp-client-0.1.0-all.jar path/to/build/index.js # Node server
> ```
>
> Alternatively, you can run directly with Gradle:
>
> ```bash theme={null}
> ./gradlew run --args="path/to/server.jar"
> ```
>
> > [!NOTE]
> >
> > If you're continuing the weather tutorial from the server quickstart, your command might look something like this: `java -jar build/libs/kotlin-mcp-client-0.1.0-all.jar .../samples/weather-stdio-server/build/libs/weather-stdio-server-0.1.0-all.jar`
>
> **The client will:**
>
> 1. Connect to the specified server
> 2. List available tools
> 3. Start an interactive chat session where you can:
>    * Enter queries
>    * See tool executions
>    * Get responses from Claude
>
> ## How it works
>
> Here's a high-level workflow schema:
>
> ```mermaid theme={null}
> ---
> config:
>     theme: neutral
> ---
> sequenceDiagram
>     actor User
>     participant Client
>     participant Claude
>     participant MCP_Server as MCP Server
>     participant Tools
>
>     User->>Client: Send query
>     Client<<->>MCP_Server: Get available tools
>     Client->>Claude: Send query with tool descriptions
>     loop Until Claude answers without tool_use blocks, or MAX_TOOL_TURNS is reached
>         Claude-->>Client: Return tool_use blocks
>         Client->>MCP_Server: Request every tool execution
>         MCP_Server->>Tools: Execute chosen tools
>         Tools-->>MCP_Server: Return results
>         MCP_Server-->>Client: Send results
>         Client->>Claude: Replay assistant turn, send all tool results in one message
>     end
>     Claude-->>Client: Provide final response
>     Client-->>User: Display response
> ```
>
> When you submit a query:
>
> 1. The client gets the list of available tools from the server
> 2. Your query is sent to Claude along with tool descriptions
> 3. Claude decides which tools (if any) to use
> 4. The client executes every requested tool call through the server and forwards the `isError` flag of any call that failed
> 5. The client replays the assistant turn and sends all tool results back to Claude in one message, with the tool descriptions attached again
> 6. Steps 3 to 5 repeat until Claude answers without tool calls or `MAX_TOOL_TURNS` is reached
> 7. The response is displayed to you
>
> ## Best practices
>
> 1. **Error Handling**
>    * Check `result.isError` on every tool result and forward it with `isError(true)`, since a failing tool answers with that flag instead of throwing
>    * Keep `MAX_TOOL_TURNS` in place so a run that keeps requesting tools stops with a visible message
>    * Leverage Kotlin's type system to model errors explicitly
>    * Wrap external tool and API calls in `try-catch` blocks when exceptions are possible
>    * Provide clear and meaningful error messages
>    * Handle network timeouts and connection issues gracefully
> 2. **Security**
>    * Store API keys and secrets securely in `local.properties`, environment variables, or secret managers
>    * Validate all external responses to avoid unexpected or unsafe data usage
>    * Be cautious with permissions and trust boundaries when using tools
> 3. **Environment**
>    * Set `ANTHROPIC_API_KEY` through environment variables rather than hardcoding
>    * Use `.env` files with appropriate `.gitignore` rules for local development
>
> ## Troubleshooting
>
> ### Server Path Issues
>
> * Double-check the path to your server script is correct
> * Use the absolute path if the relative path isn't working
> * For Windows users, make sure to use forward slashes (/) or escaped backslashes (\\) in the path
> * Make sure that the required runtime is installed (java for Java, npm for Node.js, or uv for Python)
> * Verify the server file has the correct extension (.jar for Java, .js for Node.js or .py for Python)
>
> Example of correct path usage:
>
> ```bash theme={null}
> # Relative path
> java -jar build/libs/kotlin-mcp-client-0.1.0-all.jar ./server/build/libs/server.jar
>
> # Absolute path
> java -jar build/libs/kotlin-mcp-client-0.1.0-all.jar /Users/username/projects/mcp-server/build/libs/server.jar
>
> # Windows path (either format works)
> java -jar build/libs/kotlin-mcp-client-0.1.0-all.jar C:/projects/mcp-server/build/libs/server.jar
> java -jar build/libs/kotlin-mcp-client-0.1.0-all.jar C:\\projects\\mcp-server\\build\\libs\\server.jar
> ```
>
> ### Build Issues
>
> * Use `./gradlew build` or `./gradlew shadowJar` (not `./gradlew jar`) to create the shadow JAR with all dependencies
> * If you get JDK version errors, ensure your installed JDK is version 17 or higher
>
> ### Response Timing
>
> * The first response might take up to 30 seconds to return
> * This is normal and happens while:
>   * The server initializes
>   * Claude processes the query
>   * Tools are being executed
> * Subsequent responses are typically faster
> * Don't interrupt the process during this initial waiting period
>
> ### Common Error Messages
>
> If you see:
>
> * `Connection closed`: Check your server path, and run the server command directly to see whether it starts
> * `Tool execution failed`: Verify the tool's required environment variables are set
> * `[Stopped after 10 tool-use turns]`: Claude was still requesting tools when `MAX_TOOL_TURNS` ran out, so raise the cap or narrow the query
> * `ANTHROPIC_API_KEY is not set`: Check your environment variables

## Next steps

> [card] [Example servers](/examples)
>
> Check out our gallery of official MCP servers and implementations