# Build an MCP server
Source: https://modelcontextprotocol.io/docs/2026-07-28/develop/build-server

Get started building your own server to use in Claude for Desktop and other clients.

In this tutorial, we'll build a simple MCP weather server and connect it to a host, Claude for Desktop.

### What we'll be building

We'll build a server that exposes two tools: `get_alerts` and `get_forecast`. Then we'll connect the server to an MCP host (in this case, Claude for Desktop):

![](https://mintcdn.com/mcp/4ZXF1PrDkEaJvXpn/images/current-weather.png?fit=max\&auto=format\&n=4ZXF1PrDkEaJvXpn\&q=85\&s=dce7b2f8a06c20ba358e4bd2e75fa4c7)

> [!NOTE]
>
> Servers can connect to any client. We've chosen Claude for Desktop here for simplicity, but we also have a guide on [building your own client](/docs/2026-07-28/develop/build-client).

### Core MCP Concepts

MCP servers can provide three main types of capabilities:

1. **[Resources](/docs/2026-07-28/learn/server-concepts#resources)**: File-like data that can be read by clients (like API responses or file contents)
2. **[Tools](/docs/2026-07-28/learn/server-concepts#tools)**: Functions that can be called by the LLM (with user approval)
3. **[Prompts](/docs/2026-07-28/learn/server-concepts#prompts)**: Pre-written templates that help users accomplish specific tasks

This tutorial will primarily focus on tools.

> [tab] Python
>
> Let's get started with building our weather server! [You can find the complete code for what we'll be building here.](https://github.com/modelcontextprotocol/quickstart-resources/tree/main/weather-server-python)
>
> ### Prerequisite knowledge
>
> This quickstart assumes you have familiarity with:
>
> * Python
> * LLMs like Claude
>
> ### Logging in MCP Servers
>
> When implementing MCP servers, be careful about how you handle logging:
>
> **For STDIO-based servers:** Never write to stdout. Writing to stdout will corrupt the JSON-RPC messages and break your server. The `print()` function writes to stdout by default, so keep it out of a STDIO server entirely.
>
> **For HTTP-based servers:** Standard output logging is fine since it doesn't interfere with HTTP responses.
>
> ### Best Practices
>
> * Use the standard library `logging` module, which writes to stderr.
> * Create one logger per module with `logging.getLogger(__name__)` and call it from your tools.
>
> ### Quick Examples
>
> ```python theme={null}
> import logging
>
> logger = logging.getLogger(__name__)
>
> # ❌ Bad (STDIO)
> print("Processing request")
>
> # ✅ Good (STDIO)
> logger.info("Processing request")  # writes to stderr
> ```
>
> ### System requirements
>
> * Python 3.11 or higher installed.
> * You must use the [Python MCP SDK](https://github.com/modelcontextprotocol/python-sdk) 2.4.0 or higher (see the [SDK documentation](https://py.sdk.modelcontextprotocol.io/)).
>
> ### Set up your environment
>
> First, let's install `uv` and set up our Python project and environment:
>
> ```bash macOS/Linux theme={null}
> curl -LsSf https://astral.sh/uv/install.sh | sh
> ```
>
> ```powershell Windows theme={null}
> powershell -ExecutionPolicy ByPass -c "irm https://astral.sh/uv/install.ps1 | iex"
> ```
>
> Make sure to restart your terminal afterwards to ensure that the `uv` command gets picked up.
>
> Now, let's create and set up our project:
>
> ```bash macOS/Linux theme={null}
> # Create a new directory for our project
> uv init weather
> cd weather
>
> # Create virtual environment and activate it
> uv venv
> source .venv/bin/activate
>
> # Install dependencies
> uv add "mcp[cli]"
>
> # Create our server file
> touch weather.py
> ```
>
> ```powershell Windows theme={null}
> # Create a new directory for our project
> uv init weather
> cd weather
>
> # Create virtual environment and activate it
> uv venv
> .venv\Scripts\activate
>
> # Install dependencies
> uv add mcp[cli]
>
> # Create our server file
> new-item weather.py
> ```
>
> Now let's dive into building your server.
>
> ## Building your server
>
> ### Importing packages and setting up the instance
>
> Add these to the top of your `weather.py`:
>
> ```python theme={null}
> from typing import Annotated, Any
>
> import httpx2
> from mcp.server import MCPServer
> from mcp.server.mcpserver.exceptions import ToolError
> from mcp.types import CallToolResult, TextContent, ToolAnnotations
> from pydantic import BaseModel, Field
>
> # Initialize the MCP server.
> mcp = MCPServer("weather", version="1.0.0", subscriptions=False)
>
> # Constants
> NWS_API_BASE = "https://api.weather.gov"
> USER_AGENT = "weather-app/1.0"
>
> # Hints for hosts: both tools only read data, and they read it from an outside
> # service (the NWS API).
> WEATHER_TOOL_ANNOTATIONS = ToolAnnotations(
>     read_only_hint=True,
>     destructive_hint=False,
>     idempotent_hint=True,
>     open_world_hint=True,
> )
> ```
>
> `httpx2` is the HTTP client the SDK itself depends on, and `pydantic` is the library it uses for schemas, so installing `mcp` already brought them both in.
>
> The `MCPServer` class uses Python type hints and docstrings to automatically generate tool definitions, making it easy to create and maintain MCP tools. `subscriptions=False` keeps the server from claiming to send list-change notifications, which it never does.
>
> `WEATHER_TOOL_ANNOTATIONS` holds the [annotations](/specification/2026-07-28/schema#toolannotations) that both tools share. They tell a host that the tools only read data, and that the data comes from an outside service, so a host can, for example, run them without asking the user to confirm each call. Annotations are hints, not guarantees: a host should rely on them only for servers it trusts.
>
> ### Data structures
>
> Next, let's define the data our tools return:
>
> ```python theme={null}
> class Alert(BaseModel):
>     """One active weather alert."""
>
>     event: str = Field(description="The kind of weather event")
>     area: str = Field(description="The area the alert covers")
>     severity: str = Field(description="How severe the event is")
>     description: str = Field(description="What is happening")
>     instructions: str = Field(description="What people in the area should do")
>
>
> class Alerts(BaseModel):
>     """Active weather alerts for a US state."""
>
>     alerts: list[Alert] = Field(description="Active alerts, empty if there are none")
>
>
> class Period(BaseModel):
>     """One period of a forecast."""
>
>     name: str = Field(description="Label for the period, e.g. Tonight or Tuesday")
>     temperature: int = Field(description="Forecast temperature")
>     temperature_unit: str = Field(description="Unit of the temperature, F or C")
>     wind_speed: str = Field(description="Wind speed, e.g. 10 to 15 mph")
>     wind_direction: str = Field(description="Wind direction as a compass point")
>     detailed_forecast: str = Field(description="Prose description of the period")
>
>
> class Forecast(BaseModel):
>     """The forecast for a location."""
>
>     latitude: float = Field(description="Latitude the forecast is for")
>     longitude: float = Field(description="Longitude the forecast is for")
>     periods: list[Period] = Field(description="The forecast periods, soonest first")
> ```
>
> The SDK turns `Alerts` and `Forecast` into the output schemas of the two tools. An output schema tells clients what shape of data to expect, and each `description` explains a field to whoever reads the schema.
>
> ### Helper functions
>
> Next, let's add our helper functions for querying and formatting the data from the National Weather Service API:
>
> ```python theme={null}
> async def make_nws_request(url: str) -> dict[str, Any] | None:
>     """Make a request to the NWS API with proper error handling."""
>     headers = {"User-Agent": USER_AGENT, "Accept": "application/geo+json"}
>     async with httpx2.AsyncClient() as client:
>         try:
>             response = await client.get(url, headers=headers, timeout=30.0)
>             response.raise_for_status()
>             return response.json()
>         except Exception:
>             return None
>
>
> def format_alert(alert: Alert) -> str:
>     return "\n".join(
>         [
>             f"Event: {alert.event}",
>             f"Area: {alert.area}",
>             f"Severity: {alert.severity}",
>             f"Description: {alert.description}",
>             f"Instructions: {alert.instructions}",
>         ]
>     )
>
>
> def format_period(period: Period) -> str:
>     return "\n".join(
>         [
>             f"{period.name}:",
>             f"Temperature: {period.temperature}°{period.temperature_unit}",
>             f"Wind: {period.wind_speed} {period.wind_direction}",
>             f"Forecast: {period.detailed_forecast}",
>         ]
>     )
> ```
>
> ### Implementing tool execution
>
> The tool execution handler is responsible for actually executing the logic of each tool. Let's add it:
>
> ```python theme={null}
> # Returning a CallToolResult sends hand-formatted text alongside the structured
> # content; returning the model alone would send its JSON as the text.
> @mcp.tool(title="Get Weather Alerts", annotations=WEATHER_TOOL_ANNOTATIONS)
> async def get_alerts(
>     state: Annotated[str, Field(min_length=2, max_length=2, description="Two-letter US state code (e.g. CA, NY)")],
> ) -> Annotated[CallToolResult, Alerts]:
>     """Get weather alerts for a US state."""
>     state_code = state.upper()
>     url = f"{NWS_API_BASE}/alerts/active/area/{state_code}"
>     data = await make_nws_request(url)
>
>     if not data or "features" not in data:
>         raise ToolError(f"Unable to fetch alerts for {state_code}.")
>
>     # No alerts is an empty list, not an error.
>     #
>     # `or` rather than a `get` default: NWS sends these fields as explicit
>     # nulls rather than omitting them, and a default only covers a missing key.
>     alerts = Alerts(
>         alerts=[
>             Alert(
>                 event=props.get("event") or "Unknown",
>                 area=props.get("areaDesc") or "Unknown",
>                 severity=props.get("severity") or "Unknown",
>                 description=props.get("description") or "No description available",
>                 instructions=props.get("instruction") or "No specific instructions provided",
>             )
>             for props in (feature["properties"] for feature in data["features"])
>         ]
>     )
>
>     if alerts.alerts:
>         text = "\n---\n".join(format_alert(alert) for alert in alerts.alerts)
>     else:
>         text = f"No active alerts for {state_code}."
>     return CallToolResult(
>         content=[TextContent(type="text", text=text)],
>         structured_content=alerts.model_dump(mode="json"),
>     )
>
>
> @mcp.tool(title="Get Weather Forecast", annotations=WEATHER_TOOL_ANNOTATIONS)
> async def get_forecast(
>     latitude: Annotated[float, Field(ge=-90, le=90, description="Latitude of the location")],
>     longitude: Annotated[float, Field(ge=-180, le=180, description="Longitude of the location")],
> ) -> Annotated[CallToolResult, Forecast]:
>     """Get weather forecast for a location."""
>     # First get the forecast grid endpoint. NWS redirects coordinates with more
>     # than 4 decimal places, so round them.
>     points_url = f"{NWS_API_BASE}/points/{latitude:.4f},{longitude:.4f}"
>     points_data = await make_nws_request(points_url)
>
>     # Get the forecast URL from the points response
>     forecast_url = (points_data or {}).get("properties", {}).get("forecast")
>     if not forecast_url:
>         raise ToolError("Unable to fetch forecast data for this location.")
>
>     forecast_data = await make_nws_request(forecast_url)
>
>     if not forecast_data:
>         raise ToolError("Unable to fetch detailed forecast.")
>
>     periods = forecast_data["properties"]["periods"][:5]  # Only show next 5 periods
>     if not periods:
>         raise ToolError("No forecast periods available.")
>
>     forecast = Forecast(
>         latitude=latitude,
>         longitude=longitude,
>         periods=[
>             Period(
>                 name=period["name"],
>                 temperature=period["temperature"],
>                 temperature_unit=period["temperatureUnit"],
>                 wind_speed=period["windSpeed"],
>                 wind_direction=period["windDirection"],
>                 detailed_forecast=period["detailedForecast"],
>             )
>             for period in periods
>         ],
>     )
>
>     return CallToolResult(
>         content=[TextContent(type="text", text="\n---\n".join(format_period(period) for period in forecast.periods))],
>         structured_content=forecast.model_dump(mode="json"),
>     )
> ```
>
> Each tool returns its result in two forms:
>
> * `content` holds text for the model to read.
> * `structured_content` holds the same data as JSON that matches the tool's output schema, for applications to use directly. See [Structured Content](/specification/2026-07-28/server/tools#structured-content) in the specification.
>
> The return type `Annotated[CallToolResult, Forecast]` tells the SDK that the tool builds its own `CallToolResult`, and that `Forecast` describes its structured content. The `Field` constraints on the parameters, such as `ge=-90`, become part of the input schema, and the SDK rejects a call that breaks them before your code runs.
>
> When a request to the weather service fails, the tool raises a `ToolError`. The client receives it as a tool result marked as an error, so the model can see what went wrong.
>
> ### Running the server
>
> Finally, let's initialize and run the server:
>
> ```python theme={null}
> def main():
>     # Initialize and run the server
>     mcp.run(transport="stdio")
>
>
> if __name__ == "__main__":
>     main()
> ```
>
> Your server is complete! Run `uv run weather.py` to start the MCP server, which will listen for messages from MCP hosts.
>
> Let's now test your server from an existing MCP host, Claude for Desktop.
>
> ## Testing your server with Claude for Desktop
>
> First, make sure you have Claude for Desktop installed. [You can install the latest version
> here.](https://claude.ai/download) If you already have Claude for Desktop, **make sure it's updated to the latest version.**
>
> We'll need to configure Claude for Desktop for whichever MCP servers you want to use. To do this, open your Claude for Desktop App configuration at `~/Library/Application Support/Claude/claude_desktop_config.json` in a text editor. Make sure to create the file if it doesn't exist.
>
> For example, if you have [VS Code](https://code.visualstudio.com/) installed:
>
> ```bash Linux theme={null}
> code ~/.config/Claude/claude_desktop_config.json
> ```
>
> ```bash macOS theme={null}
> code ~/Library/Application\ Support/Claude/claude_desktop_config.json
> ```
>
> ```powershell Windows theme={null}
> code $env:AppData\Claude\claude_desktop_config.json
> ```
>
> You'll then add your servers in the `mcpServers` key. The MCP UI elements will only show up in Claude for Desktop if at least one server is properly configured.
>
> In this case, we'll add our single weather server like so:
>
> ```json macOS/Linux theme={null}
> {
>   "mcpServers": {
>     "weather": {
>       "command": "uv",
>       "args": [
>         "--directory",
>         "/ABSOLUTE/PATH/TO/PARENT/FOLDER/weather",
>         "run",
>         "weather.py"
>       ]
>     }
>   }
> }
> ```
>
> ```json Windows theme={null}
> {
>   "mcpServers": {
>     "weather": {
>       "command": "uv",
>       "args": [
>         "--directory",
>         "C:\\ABSOLUTE\\PATH\\TO\\PARENT\\FOLDER\\weather",
>         "run",
>         "weather.py"
>       ]
>     }
>   }
> }
> ```
>
> > [!WARNING]
> >
> > You may need to put the full path to the `uv` executable in the `command` field. You can get this by running `which uv` on macOS/Linux or `where.exe uv` on Windows.
>
> > [!NOTE]
> >
> > Make sure you pass in the absolute path to your server. You can get this by running `pwd` on macOS/Linux or `cd` on Windows Command Prompt. On Windows, remember to use double backslashes (`\\`) or forward slashes (`/`) in the JSON path.
>
> This tells Claude for Desktop:
>
> 1. There's an MCP server named "weather"
> 2. To launch it by running `uv --directory /ABSOLUTE/PATH/TO/PARENT/FOLDER/weather run weather.py`
>
> Save the file, and restart **Claude for Desktop**.

> [tab] TypeScript
>
> Let's get started with building our weather server! [You can find the complete code for what we'll be building here.](https://github.com/modelcontextprotocol/quickstart-resources/tree/main/weather-server-typescript)
>
> ### Prerequisite knowledge
>
> This quickstart assumes you have familiarity with:
>
> * TypeScript
> * LLMs like Claude
>
> ### Logging in MCP Servers
>
> When implementing MCP servers, be careful about how you handle logging:
>
> **For STDIO-based servers:** Never use `console.log()`, as it writes to standard output (stdout) by default. Writing to stdout will corrupt the JSON-RPC messages and break your server.
>
> **For HTTP-based servers:** Standard output logging is fine since it doesn't interfere with HTTP responses.
>
> ### Best Practices
>
> * Use `console.error()` which writes to stderr, or use a logging library that writes to stderr or files.
>
> ### Quick Examples
>
> ```javascript theme={null}
> // ❌ Bad (STDIO)
> console.log("Server started");
>
> // ✅ Good (STDIO)
> console.error("Server started"); // stderr is safe
> ```
>
> ### System requirements
>
> * Node.js 24 or higher installed.
> * You must use the [TypeScript MCP SDK](https://github.com/modelcontextprotocol/typescript-sdk) 2.0.0 or higher (see the [SDK documentation](https://ts.sdk.modelcontextprotocol.io/v2/)).
>
> ### Set up your environment
>
> First, let's install Node.js and npm if you haven't already. You can download them from [nodejs.org](https://nodejs.org/).
> Verify your Node.js installation:
>
> ```bash theme={null}
> node --version
> npm --version
> ```
>
> Now, let's create and set up our project:
>
> ```bash macOS/Linux theme={null}
> # Create a new directory for our project
> mkdir weather
> cd weather
>
> # Initialize a new npm project
> npm init -y
>
> # Install dependencies
> npm install @modelcontextprotocol/server zod
> npm install -D @types/node typescript
>
> # Create our files
> mkdir src
> touch src/index.ts
> ```
>
> ```powershell Windows theme={null}
> # Create a new directory for our project
> md weather
> cd weather
>
> # Initialize a new npm project
> npm init -y
>
> # Install dependencies
> npm install @modelcontextprotocol/server zod
> npm install -D @types/node typescript
>
> # Create our files
> md src
> new-item src\index.ts
> ```
>
> Update your package.json to add type: "module" and a build script:
>
> ```json package.json theme={null}
> {
>   "type": "module",
>   "bin": {
>     "weather": "./build/index.js"
>   },
>   "scripts": {
>     "build": "tsc && node -e \"require('fs').chmodSync('build/index.js', '755')\""
>   },
>   "files": ["build"]
> }
> ```
>
> Create a `tsconfig.json` in the root of your project:
>
> ```json tsconfig.json theme={null}
> {
>   "compilerOptions": {
>     "target": "ES2022",
>     "module": "Node16",
>     "moduleResolution": "Node16",
>     "types": ["node"],
>     "outDir": "./build",
>     "rootDir": "./src",
>     "strict": true,
>     "esModuleInterop": true,
>     "skipLibCheck": true,
>     "forceConsistentCasingInFileNames": true
>   },
>   "include": ["src/**/*"],
>   "exclude": ["node_modules"]
> }
> ```
>
> Now let's dive into building your server.
>
> ## Building your server
>
> ### Importing packages and setting up constants
>
> Add these to the top of your `src/index.ts`:
>
> ```typescript theme={null}
> import { McpServer } from "@modelcontextprotocol/server";
> import { serveStdio } from "@modelcontextprotocol/server/stdio";
> import * as z from "zod/v4";
>
> const NWS_API_BASE = "https://api.weather.gov";
> const USER_AGENT = "weather-app/1.0";
> ```
>
> ### Requesting weather data
>
> Next, let's add a helper function that queries the National Weather Service API, and the types of the responses we use:
>
> ```typescript theme={null}
> // Helper function for making NWS API requests
> async function makeNWSRequest<T>(url: string): Promise<T | null> {
>   const headers = {
>     "User-Agent": USER_AGENT,
>     Accept: "application/geo+json",
>   };
>
>   try {
>     const response = await fetch(url, {
>       headers,
>       signal: AbortSignal.timeout(30_000),
>     });
>     if (!response.ok) {
>       throw new Error(`HTTP error! status: ${response.status}`);
>     }
>     return (await response.json()) as T;
>   } catch (error) {
>     console.error("Error making NWS request:", error);
>     return null;
>   }
> }
>
> interface AlertFeature {
>   properties: {
>     event?: string;
>     areaDesc?: string;
>     severity?: string;
>     description?: string;
>     instruction?: string;
>   };
> }
>
> interface ForecastPeriod {
>   name?: string;
>   temperature: number;
>   temperatureUnit?: string;
>   windSpeed?: string;
>   windDirection?: string;
>   detailedForecast?: string;
> }
>
> interface AlertsResponse {
>   features: AlertFeature[];
> }
>
> interface PointsResponse {
>   properties: {
>     forecast?: string;
>   };
> }
>
> interface ForecastResponse {
>   properties: {
>     periods: ForecastPeriod[];
>   };
> }
> ```
>
> ### Output schemas
>
> Now let's define the data our tools return:
>
> ```typescript theme={null}
> /** The output schema of `get_alerts`. */
> const alertsOutputSchema = z.object({
>   alerts: z
>     .array(
>       z.object({
>         event: z.string().describe("The kind of weather event"),
>         area: z.string().describe("The area the alert covers"),
>         severity: z.string().describe("How severe the event is"),
>         description: z.string().describe("What is happening"),
>         instructions: z.string().describe("What people in the area should do"),
>       }),
>     )
>     .describe("Active alerts, empty if there are none"),
> });
>
> /** The output schema of `get_forecast`. */
> const forecastOutputSchema = z.object({
>   latitude: z.number().describe("Latitude the forecast is for"),
>   longitude: z.number().describe("Longitude the forecast is for"),
>   periods: z
>     .array(
>       z.object({
>         name: z.string(),
>         temperature: z.number().int(),
>         temperature_unit: z.string(),
>         wind_speed: z.string(),
>         wind_direction: z.string(),
>         detailed_forecast: z.string(),
>       }),
>     )
>     .describe("The forecast periods, soonest first"),
> });
>
> type Alert = z.infer<typeof alertsOutputSchema>["alerts"][number];
> type Forecast = z.infer<typeof forecastOutputSchema>;
> ```
>
> An output schema tells clients what shape of data to expect, and each `describe()` explains a field to whoever reads the schema. `z.infer` derives the TypeScript types from the schemas, so the compiler checks that your code returns matching data.
>
> `get_alerts` wraps its list in an object because clients that use protocol version 2025-11-25 or earlier only accept an object at the top level of an output schema.
>
> ### Formatting helpers
>
> Let's also add helper functions that turn the data into text for the model:
>
> ```typescript theme={null}
> // Format alert data for the model to read
> function formatAlert(alert: Alert): string {
>   return [
>     `Event: ${alert.event}`,
>     `Area: ${alert.area}`,
>     `Severity: ${alert.severity}`,
>     `Description: ${alert.description}`,
>     `Instructions: ${alert.instructions}`,
>   ].join("\n");
> }
>
> function formatPeriod(period: Forecast["periods"][number]): string {
>   return [
>     `${period.name}:`,
>     `Temperature: ${period.temperature}°${period.temperature_unit}`,
>     `Wind: ${period.wind_speed} ${period.wind_direction}`,
>     `Forecast: ${period.detailed_forecast}`,
>   ].join("\n");
> }
> ```
>
> ### Implementing tool execution
>
> The tool execution handler is responsible for actually executing the logic of each tool. First, add the annotations that both tools share:
>
> ```typescript theme={null}
> // Hints for hosts: both tools only read data, and they read it from an outside
> // service (the NWS API).
> const weatherToolAnnotations = {
>   readOnlyHint: true,
>   destructiveHint: false,
>   idempotentHint: true,
>   openWorldHint: true,
> };
> ```
>
> [Annotations](/specification/2026-07-28/schema#toolannotations) tell a host that the tools only read data, and that the data comes from an outside service, so a host can, for example, run them without asking the user to confirm each call. Annotations are hints, not guarantees: a host should rely on them only for servers it trusts.
>
> Then add a `buildServer()` function that creates the server instance and registers both tools on it:
>
> ```typescript theme={null}
> function buildServer(): McpServer {
>   const server = new McpServer({
>     name: "weather",
>     version: "1.0.0",
>   });
>
>   server.registerTool(
>     "get_alerts",
>     {
>       title: "Get Weather Alerts",
>       annotations: weatherToolAnnotations,
>       description: "Get weather alerts for a US state.",
>       inputSchema: z.object({
>         state: z
>           .string()
>           .length(2)
>           .describe("Two-letter US state code (e.g. CA, NY)"),
>       }),
>       outputSchema: alertsOutputSchema,
>     },
>     async ({ state }) => {
>       const stateCode = state.toUpperCase();
>       const alertsUrl = `${NWS_API_BASE}/alerts/active/area/${stateCode}`;
>       const alertsData = await makeNWSRequest<AlertsResponse>(alertsUrl);
>
>       if (!alertsData) {
>         throw new Error(`Unable to fetch alerts for ${stateCode}.`);
>       }
>
>       // No alerts is an empty list, not an error.
>       // `??` catches the nulls NWS sends for these fields; it does not omit
>       // them, so a key-missing default would not fire.
>       const alerts: Alert[] = (alertsData.features ?? []).map((feature) => ({
>         event: feature.properties.event ?? "Unknown",
>         area: feature.properties.areaDesc ?? "Unknown",
>         severity: feature.properties.severity ?? "Unknown",
>         description:
>           feature.properties.description ?? "No description available",
>         instructions:
>           feature.properties.instruction ?? "No specific instructions provided",
>       }));
>
>       const text =
>         alerts.length === 0
>           ? `No active alerts for ${stateCode}.`
>           : alerts.map(formatAlert).join("\n---\n");
>
>       return {
>         content: [{ type: "text", text }],
>         structuredContent: { alerts },
>       };
>     },
>   );
>
>   server.registerTool(
>     "get_forecast",
>     {
>       title: "Get Weather Forecast",
>       annotations: weatherToolAnnotations,
>       description: "Get weather forecast for a location.",
>       inputSchema: z.object({
>         latitude: z
>           .number()
>           .min(-90)
>           .max(90)
>           .describe("Latitude of the location"),
>         longitude: z
>           .number()
>           .min(-180)
>           .max(180)
>           .describe("Longitude of the location"),
>       }),
>       outputSchema: forecastOutputSchema,
>     },
>     async ({ latitude, longitude }) => {
>       // Get grid point data
>       const pointsUrl = `${NWS_API_BASE}/points/${latitude.toFixed(4)},${longitude.toFixed(4)}`;
>       const pointsData = await makeNWSRequest<PointsResponse>(pointsUrl);
>
>       const forecastUrl = pointsData?.properties?.forecast;
>       if (!forecastUrl) {
>         throw new Error("Unable to fetch forecast data for this location.");
>       }
>
>       // Get forecast data
>       const forecastData = await makeNWSRequest<ForecastResponse>(forecastUrl);
>       if (!forecastData) {
>         throw new Error("Unable to fetch detailed forecast.");
>       }
>
>       const rawPeriods = forecastData.properties?.periods ?? [];
>       if (rawPeriods.length === 0) {
>         throw new Error("No forecast periods available.");
>       }
>
>       const forecast: Forecast = {
>         latitude,
>         longitude,
>         // Only show the next 5 periods.
>         periods: rawPeriods.slice(0, 5).map((period) => ({
>           name: period.name ?? "Unknown",
>           temperature: period.temperature,
>           temperature_unit: period.temperatureUnit ?? "F",
>           wind_speed: period.windSpeed ?? "Unknown",
>           wind_direction: period.windDirection ?? "Unknown",
>           detailed_forecast: period.detailedForecast ?? "No forecast available",
>         })),
>       };
>
>       const text = forecast.periods.map(formatPeriod).join("\n---\n");
>
>       return { content: [{ type: "text", text }], structuredContent: forecast };
>     },
>   );
>
>   return server;
> }
> ```
>
> Each tool returns its result in two forms:
>
> * `content` holds text for the model to read.
> * `structuredContent` holds the same data as JSON that matches the tool's output schema, for applications to use directly. See [Structured Content](/specification/2026-07-28/server/tools#structured-content) in the specification.
>
> The constraints in each `inputSchema`, such as `.min(-90)`, become part of the schema that clients see, and the SDK rejects a call that breaks them before your code runs.
>
> When a request to the weather service fails, the tool throws an error. The client receives it as a tool result marked as an error, so the model can see what went wrong.
>
> ### Running the server
>
> Finally, serve the server over stdio:
>
> ```typescript theme={null}
> // One factory serves both protocol eras.
> serveStdio(buildServer, {
>   onerror: (error) => {
>     console.error("Weather MCP Server error:", error);
>   },
> });
> console.error("Weather MCP Server running on stdio");
> ```
>
> `serveStdio` negotiates the protocol revision with each client, so the same server answers both 2026-07-28 clients and clients that still open with the 2025-era `initialize` handshake. It calls `buildServer()` whenever it needs an instance, including once for a `server/discover` probe that is discarded if the client falls back to `initialize`, which is why the factory returns a new `McpServer` on every call. Wiring the server by hand with `server.connect(new StdioServerTransport())` still compiles, but a server started that way only serves 2025-era clients.
>
> Your server is complete! Make sure to run `npm run build` to build it. This is a very important step in getting your server to connect.
>
> To check that the server answers 2026-07-28 clients, list its tools with the [Inspector CLI](/docs/2026-07-28/tools/inspector/cli) in the `modern` [protocol era](/docs/2026-07-28/tools/inspector/protocol-eras):
>
> ```bash theme={null}
> npx @modelcontextprotocol/inspector --cli node build/index.js --protocol-era modern --method tools/list
> ```
>
> The Inspector defaults to the `legacy` era, which only exercises the 2025-era handshake, so run the same command once more with `--protocol-era legacy`. Both runs list `get_alerts` and `get_forecast`.
>
> Let's now test your server from an existing MCP host, Claude for Desktop.
>
> ## Testing your server with Claude for Desktop
>
> First, make sure you have Claude for Desktop installed. [You can install the latest version
> here.](https://claude.ai/download) If you already have Claude for Desktop, **make sure it's updated to the latest version.**
>
> We'll need to configure Claude for Desktop for whichever MCP servers you want to use. To do this, open your Claude for Desktop App configuration at `~/Library/Application Support/Claude/claude_desktop_config.json` in a text editor. Make sure to create the file if it doesn't exist.
>
> For example, if you have [VS Code](https://code.visualstudio.com/) installed:
>
> ```bash Linux theme={null}
> code ~/.config/Claude/claude_desktop_config.json
> ```
>
> ```bash macOS theme={null}
> code ~/Library/Application\ Support/Claude/claude_desktop_config.json
> ```
>
> ```powershell Windows theme={null}
> code $env:AppData\Claude\claude_desktop_config.json
> ```
>
> You'll then add your servers in the `mcpServers` key. The MCP UI elements will only show up in Claude for Desktop if at least one server is properly configured.
>
> In this case, we'll add our single weather server like so:
>
> ```json macOS/Linux theme={null}
> {
>   "mcpServers": {
>     "weather": {
>       "command": "node",
>       "args": ["/ABSOLUTE/PATH/TO/PARENT/FOLDER/weather/build/index.js"]
>     }
>   }
> }
> ```
>
> ```json Windows theme={null}
> {
>   "mcpServers": {
>     "weather": {
>       "command": "node",
>       "args": [
>         "C:\\ABSOLUTE\\PATH\\TO\\PARENT\\FOLDER\\weather\\build\\index.js"
>       ]
>     }
>   }
> }
> ```
>
> > [!WARNING]
> >
> > You may need to put the full path to the `node` executable in the `command` field. You can get this by running `which node` on macOS/Linux or `where.exe node` on Windows.
>
> > [!NOTE]
> >
> > Make sure you pass in the absolute path to your server. You can get this by running `pwd` on macOS/Linux or `cd` on Windows Command Prompt. On Windows, remember to use double backslashes (`\\`) or forward slashes (`/`) in the JSON path.
>
> This tells Claude for Desktop:
>
> 1. There's an MCP server named "weather"
> 2. To launch it by running `node /ABSOLUTE/PATH/TO/PARENT/FOLDER/weather/build/index.js`
>
> Save the file, and restart **Claude for Desktop**.

> [tab] C#
>
> Let's get started with building our weather server! [You can find the complete code for what we'll be building here.](https://github.com/modelcontextprotocol/csharp-sdk/tree/main/samples/QuickstartWeatherServer)
>
> ### Prerequisite knowledge
>
> This quickstart assumes you have familiarity with:
>
> * C#
> * LLMs like Claude
> * .NET 10 or higher
>
> ### Logging in MCP Servers
>
> When implementing MCP servers, be careful about how you handle logging:
>
> **For STDIO-based servers:** Never use `Console.WriteLine()` or `Console.Write()`, as they write to standard output (stdout). Writing to stdout will corrupt the JSON-RPC messages and break your server.
>
> **For HTTP-based servers:** Standard output logging is fine since it doesn't interfere with HTTP responses.
>
> ### Best Practices
>
> * Use a logging library that writes to stderr or files.
>
> ### System requirements
>
> * [.NET 10 SDK](https://dotnet.microsoft.com/download/dotnet/10.0) or higher installed.
>
> ### Set up your environment
>
> First, let's install `dotnet` if you haven't already. You can download `dotnet` from [official Microsoft .NET website](https://dotnet.microsoft.com/download/). Verify your `dotnet` installation:
>
> ```bash theme={null}
> dotnet --version
> ```
>
> Now, let's create and set up your project:
>
> ```bash macOS/Linux theme={null}
> # Create a new directory for our project
> mkdir weather
> cd weather
> # Initialize a new C# project
> dotnet new console
> ```
>
> ```powershell Windows theme={null}
> # Create a new directory for our project
> mkdir weather
> cd weather
> # Initialize a new C# project
> dotnet new console
> ```
>
> After running `dotnet new console`, you will be presented with a new C# project.
> You can open the project in your favorite IDE, such as [Visual Studio](https://visualstudio.microsoft.com/) or [Rider](https://www.jetbrains.com/rider/).
> Alternatively, you can create a C# application using the [Visual Studio project wizard](https://learn.microsoft.com/en-us/visualstudio/get-started/csharp/tutorial-console?view=vs-2022).
> After creating the project, add NuGet package for the Model Context Protocol SDK and hosting:
>
> ```bash theme={null}
> # Add the Model Context Protocol SDK NuGet package
> dotnet add package ModelContextProtocol
> # Add the .NET Hosting NuGet package
> dotnet add package Microsoft.Extensions.Hosting
> ```
>
> Now let’s dive into building your server.
>
> ## Building your server
>
> Open the `Program.cs` file in your project and replace its contents with the following code:
>
> ```csharp theme={null}
> using Microsoft.Extensions.DependencyInjection;
> using Microsoft.Extensions.Hosting;
> using ModelContextProtocol;
> using System.Net.Http.Headers;
>
> var builder = Host.CreateEmptyApplicationBuilder(settings: null);
>
> builder.Services.AddMcpServer()
>     .WithStdioServerTransport()
>     .WithToolsFromAssembly();
>
> builder.Services.AddSingleton(_ =>
> {
>     var client = new HttpClient() { BaseAddress = new Uri("https://api.weather.gov") };
>     client.DefaultRequestHeaders.UserAgent.Add(new ProductInfoHeaderValue("weather-tool", "1.0"));
>     return client;
> });
>
> var app = builder.Build();
>
> await app.RunAsync();
> ```
>
> > [!NOTE]
> >
> > When creating the `ApplicationHostBuilder`, ensure you use `CreateEmptyApplicationBuilder` instead of `CreateDefaultBuilder`. This ensures that the server does not write any additional messages to the console. This is only necessary for servers using STDIO transport.
>
> This code sets up a basic console application that uses the Model Context Protocol SDK to create an MCP server with standard I/O transport.
>
> ### Weather API helper functions
>
> Create an extension class for `HttpClient` which helps simplify JSON request handling:
>
> ```csharp theme={null}
> using System.Text.Json;
>
> internal static class HttpClientExt
> {
>     public static async Task<JsonDocument> ReadJsonDocumentAsync(this HttpClient client, string requestUri)
>     {
>         using var response = await client.GetAsync(requestUri);
>         response.EnsureSuccessStatusCode();
>         return await JsonDocument.ParseAsync(await response.Content.ReadAsStreamAsync());
>     }
> }
> ```
>
> Next, define a class with the tool execution handlers for querying and converting responses from the National Weather Service API:
>
> ```csharp theme={null}
> using ModelContextProtocol.Server;
> using System.ComponentModel;
> using System.Globalization;
> using System.Text.Json;
>
> namespace QuickstartWeatherServer.Tools;
>
> [McpServerToolType]
> public static class WeatherTools
> {
>     [McpServerTool, Description("Get weather alerts for a US state code.")]
>     public static async Task<string> GetAlerts(
>         HttpClient client,
>         [Description("The US state code to get alerts for.")] string state)
>     {
>         using var jsonDocument = await client.ReadJsonDocumentAsync($"/alerts/active/area/{state.ToUpperInvariant()}");
>         var jsonElement = jsonDocument.RootElement;
>         var alerts = jsonElement.GetProperty("features").EnumerateArray();
>
>         if (!alerts.Any())
>         {
>             return "No active alerts for this state.";
>         }
>
>         return string.Join("\n--\n", alerts.Select(alert =>
>         {
>             JsonElement properties = alert.GetProperty("properties");
>             return $"""
>                     Event: {properties.GetProperty("event").GetString()}
>                     Area: {properties.GetProperty("areaDesc").GetString()}
>                     Severity: {properties.GetProperty("severity").GetString()}
>                     Description: {properties.GetProperty("description").GetString()}
>                     Instruction: {properties.GetProperty("instruction").GetString()}
>                     """;
>         }));
>     }
>
>     [McpServerTool, Description("Get weather forecast for a location.")]
>     public static async Task<string> GetForecast(
>         HttpClient client,
>         [Description("Latitude of the location.")] double latitude,
>         [Description("Longitude of the location.")] double longitude)
>     {
>         var pointUrl = string.Create(CultureInfo.InvariantCulture, $"/points/{latitude},{longitude}");
>         using var jsonDocument = await client.ReadJsonDocumentAsync(pointUrl);
>         var forecastUrl = jsonDocument.RootElement.GetProperty("properties").GetProperty("forecast").GetString()
>             ?? throw new Exception($"No forecast URL provided by {client.BaseAddress}points/{latitude},{longitude}");
>
>         using var forecastDocument = await client.ReadJsonDocumentAsync(forecastUrl);
>         var periods = forecastDocument.RootElement.GetProperty("properties").GetProperty("periods").EnumerateArray();
>
>         return string.Join("\n---\n", periods.Select(period => $"""
>                 {period.GetProperty("name").GetString()}
>                 Temperature: {period.GetProperty("temperature").GetInt32()}°F
>                 Wind: {period.GetProperty("windSpeed").GetString()} {period.GetProperty("windDirection").GetString()}
>                 Forecast: {period.GetProperty("detailedForecast").GetString()}
>                 """));
>     }
> }
> ```
>
> ### Running the server
>
> Finally, run the server using the following command:
>
> ```bash theme={null}
> dotnet run
> ```
>
> This will start the server and listen for incoming requests on standard input/output.
>
> ## Testing your server with Claude for Desktop
>
> First, make sure you have Claude for Desktop installed. [You can install the latest version
> here.](https://claude.ai/download) If you already have Claude for Desktop, **make sure it's updated to the latest version.**
> We'll need to configure Claude for Desktop for whichever MCP servers you want to use. To do this, open your Claude for Desktop App configuration at `~/Library/Application Support/Claude/claude_desktop_config.json` in a text editor. Make sure to create the file if it doesn't exist.
> For example, if you have [VS Code](https://code.visualstudio.com/) installed:
>
> ```bash Linux theme={null}
> code ~/.config/Claude/claude_desktop_config.json
> ```
>
> ```bash macOS theme={null}
> code ~/Library/Application\ Support/Claude/claude_desktop_config.json
> ```
>
> ```powershell Windows theme={null}
> code $env:AppData\Claude\claude_desktop_config.json
> ```
>
> You'll then add your servers in the `mcpServers` key. The MCP UI elements will only show up in Claude for Desktop if at least one server is properly configured.
> In this case, we'll add our single weather server like so:
>
> ```json macOS/Linux theme={null}
> {
>   "mcpServers": {
>     "weather": {
>       "command": "dotnet",
>       "args": ["run", "--project", "/ABSOLUTE/PATH/TO/PROJECT", "--no-build"]
>     }
>   }
> }
> ```
>
> ```json Windows theme={null}
> {
>   "mcpServers": {
>     "weather": {
>       "command": "dotnet",
>       "args": [
>         "run",
>         "--project",
>         "C:\\ABSOLUTE\\PATH\\TO\\PROJECT",
>         "--no-build"
>       ]
>     }
>   }
> }
> ```
>
> This tells Claude for Desktop:
>
> 1. There's an MCP server named "weather"
> 2. To launch it by running `dotnet run --project /ABSOLUTE/PATH/TO/PROJECT --no-build`
>
> Save the file, and restart **Claude for Desktop**.

> [tab] Ruby
>
> Let's get started with building our weather server! [You can find the complete code for what we'll be building here.](https://github.com/modelcontextprotocol/quickstart-resources/tree/main/weather-server-ruby)
>
> ### Prerequisite knowledge
>
> This quickstart assumes you have familiarity with:
>
> * Ruby
> * LLMs like Claude
>
> ### Logging in MCP Servers
>
> When implementing MCP servers, be careful about how you handle logging:
>
> **For STDIO-based servers:** Never use `puts` or `print`, as they write to standard output (stdout) by default. Writing to stdout will corrupt the JSON-RPC messages and break your server.
>
> **For HTTP-based servers:** Standard output logging is fine since it doesn't interfere with HTTP responses.
>
> ### Best Practices
>
> * Use a logging library that writes to stderr or files.
>
> ### Quick Examples
>
> ```ruby theme={null}
> # ❌ Bad (STDIO)
> puts "Processing request"
>
> # ✅ Good (STDIO)
> require "logger"
> logger = Logger.new($stderr)
> logger.info("Processing request")
> ```
>
> ### System requirements
>
> * Ruby 3.4 or higher installed.
> * You must use the [Ruby MCP SDK](https://github.com/modelcontextprotocol/ruby-sdk) 1.6.0 or higher (see the [SDK documentation](https://ruby.sdk.modelcontextprotocol.io/)).
>
> ### Set up your environment
>
> First, let's make sure you have Ruby installed. You can check by running:
>
> ```bash theme={null}
> ruby --version
> ```
>
> Now, let's create and set up our project:
>
> ```bash macOS/Linux theme={null}
> # Create a new directory for our project
> mkdir weather
> cd weather
>
> # Create a Gemfile
> bundle init
>
> # Add the MCP SDK dependency
> bundle add mcp
>
> # Create our server file
> touch weather.rb
> ```
>
> ```powershell Windows theme={null}
> # Create a new directory for our project
> mkdir weather
> cd weather
>
> # Create a Gemfile
> bundle init
>
> # Add the MCP SDK dependency
> bundle add mcp
>
> # Create our server file
> new-item weather.rb
> ```
>
> Now let's dive into building your server.
>
> ## Building your server
>
> ### Importing packages and setting up constants
>
> Open `weather.rb` and add these requires and constants at the top:
>
> ```ruby theme={null}
> require "json"
> require "mcp"
> require "net/http"
> require "uri"
>
> NWS_API_BASE = "https://api.weather.gov"
> USER_AGENT = "weather-app/1.0"
>
> # Hints for hosts: both tools only read data, and they read it from an outside
> # service (the NWS API). The gem sends all four hints, so set each one
> # explicitly: its defaults (destructive, not idempotent) suit a tool that writes.
> WEATHER_TOOL_ANNOTATIONS = {
>   read_only_hint: true,
>   destructive_hint: false,
>   idempotent_hint: true,
>   open_world_hint: true
> }.freeze
> ```
>
> The `mcp` gem provides the Model Context Protocol SDK for Ruby, with classes for server implementation and stdio transport.
>
> `WEATHER_TOOL_ANNOTATIONS` holds the [annotations](/specification/2026-07-28/schema#toolannotations) that both tools share. They tell a host that the tools only read data, and that the data comes from an outside service, so a host can, for example, run them without asking the user to confirm each call. Annotations are hints, not guarantees: a host should rely on them only for servers it trusts.
>
> ### Helper methods
>
> Next, let's add helper methods for querying the National Weather Service API, formatting alerts and reporting errors:
>
> ```ruby theme={null}
> module HelperMethods
>   def make_nws_request(url)
>     uri = URI(url)
>     request = Net::HTTP::Get.new(uri)
>     request["User-Agent"] = USER_AGENT
>     request["Accept"] = "application/geo+json"
>
>     response = Net::HTTP.start(uri.hostname, uri.port, use_ssl: true, read_timeout: 30) do |http|
>       http.request(request)
>     end
>     return unless response.is_a?(Net::HTTPSuccess)
>
>     JSON.parse(response.body)
>   rescue StandardError
>     nil
>   end
>
>   def format_alert(alert)
>     <<~ALERT.chomp
>       Event: #{alert[:event]}
>       Area: #{alert[:area]}
>       Severity: #{alert[:severity]}
>       Description: #{alert[:description]}
>       Instructions: #{alert[:instructions]}
>     ALERT
>   end
>
>   # A tool that declares an output schema MUST return conforming structured
>   # content, so a failure path has to be an error result rather than a bare
>   # text one. Error results are exempt from output schema validation.
>   def error_response(text)
>     MCP::Tool::Response.new([{ type: "text", text: text }], error: true)
>   end
> end
> ```
>
> ### Implementing tool execution
>
> Now let's define our tool classes. Each tool subclasses `MCP::Tool`, describes itself with class-level declarations, and implements its logic in a `call` class method. Let's start with `get_alerts`:
>
> ```ruby theme={null}
> class GetAlerts < MCP::Tool
>   extend HelperMethods
>
>   tool_name "get_alerts"
>   title "Get Weather Alerts"
>   description "Get weather alerts for a US state."
>   annotations(**WEATHER_TOOL_ANNOTATIONS)
>   input_schema(
>     properties: {
>       state: {
>         type: "string",
>         minLength: 2,
>         maxLength: 2,
>         description: "Two-letter US state code (e.g. CA, NY)"
>       }
>     },
>     required: ["state"]
>   )
>
>   output_schema(
>     properties: {
>       alerts: {
>         type: "array",
>         description: "Active alerts, empty if there are none",
>         items: {
>           type: "object",
>           properties: {
>             event: { type: "string", description: "The kind of weather event" },
>             area: { type: "string", description: "The area the alert covers" },
>             severity: { type: "string", description: "How severe the event is" },
>             description: { type: "string", description: "What is happening" },
>             instructions: { type: "string", description: "What people in the area should do" }
>           },
>           required: ["event", "area", "severity", "description", "instructions"]
>         }
>       }
>     },
>     required: ["alerts"]
>   )
>
>   class << self
>     def call(state:, server_context: nil)
>       state_code = state.upcase
>       data = make_nws_request("#{NWS_API_BASE}/alerts/active/area/#{state_code}")
>       return error_response("Unable to fetch alerts for #{state_code}.") unless data.is_a?(Hash) && data["features"]
>
>       # No alerts is an empty list, not an error.
>       alerts = data["features"].map do |feature|
>         properties = feature["properties"] || {}
>         {
>           event: properties["event"] || "Unknown",
>           area: properties["areaDesc"] || "Unknown",
>           severity: properties["severity"] || "Unknown",
>           description: properties["description"] || "No description available",
>           instructions: properties["instruction"] || "No specific instructions provided"
>         }
>       end
>
>       text = if alerts.empty?
>         "No active alerts for #{state_code}."
>       else
>         alerts.map { |alert| format_alert(alert) }.join("\n---\n")
>       end
>
>       MCP::Tool::Response.new(
>         [{ type: "text", text: text }],
>         structured_content: { alerts: alerts }
>       )
>     end
>   end
> end
> ```
>
> The `output_schema` tells clients what shape of data to expect, and each `description` explains a field to whoever reads the schema. `get_alerts` wraps its list in an object because clients that use protocol version 2025-11-25 or earlier only accept an object at the top level of an output schema.
>
> Then add `get_forecast`:
>
> ```ruby theme={null}
> class GetForecast < MCP::Tool
>   extend HelperMethods
>
>   tool_name "get_forecast"
>   title "Get Weather Forecast"
>   description "Get weather forecast for a location."
>   annotations(**WEATHER_TOOL_ANNOTATIONS)
>   input_schema(
>     properties: {
>       latitude: {
>         type: "number",
>         minimum: -90,
>         maximum: 90,
>         description: "Latitude of the location"
>       },
>       longitude: {
>         type: "number",
>         minimum: -180,
>         maximum: 180,
>         description: "Longitude of the location"
>       }
>     },
>     required: ["latitude", "longitude"]
>   )
>
>   output_schema(
>     type: "object",
>     properties: {
>       latitude: { type: "number", description: "Latitude the forecast is for" },
>       longitude: { type: "number", description: "Longitude the forecast is for" },
>       periods: {
>         type: "array",
>         description: "The forecast periods, soonest first",
>         items: {
>           type: "object",
>           properties: {
>             name: { type: "string" },
>             temperature: { type: "integer" },
>             temperature_unit: { type: "string" },
>             wind_speed: { type: "string" },
>             wind_direction: { type: "string" },
>             detailed_forecast: { type: "string" }
>           },
>           required: ["name", "temperature", "temperature_unit", "wind_speed", "wind_direction", "detailed_forecast"]
>         }
>       }
>     },
>     required: ["latitude", "longitude", "periods"]
>   )
>
>   class << self
>     def call(latitude:, longitude:, server_context: nil)
>       # First get the forecast grid endpoint. NWS redirects coordinates with more
>       # than 4 decimal places, so round them.
>       points_data = make_nws_request(format("%s/points/%.4f,%.4f", NWS_API_BASE, latitude, longitude))
>       forecast_url = points_data.dig("properties", "forecast") if points_data.is_a?(Hash)
>       return error_response("Unable to fetch forecast data for this location.") unless forecast_url
>
>       forecast_data = make_nws_request(forecast_url)
>       return error_response("Unable to fetch detailed forecast.") unless forecast_data.is_a?(Hash)
>
>       # Only show the next 5 periods.
>       periods = (forecast_data.dig("properties", "periods") || []).first(5)
>       return error_response("No forecast periods available.") if periods.empty?
>
>       forecast = {
>         latitude: latitude,
>         longitude: longitude,
>         periods: periods.map do |period|
>           {
>             name: period["name"],
>             temperature: period["temperature"],
>             temperature_unit: period["temperatureUnit"],
>             wind_speed: period["windSpeed"],
>             wind_direction: period["windDirection"],
>             detailed_forecast: period["detailedForecast"]
>           }
>         end
>       }
>
>       text = forecast[:periods].map do |period|
>         <<~FORECAST.chomp
>           #{period[:name]}:
>           Temperature: #{period[:temperature]}°#{period[:temperature_unit]}
>           Wind: #{period[:wind_speed]} #{period[:wind_direction]}
>           Forecast: #{period[:detailed_forecast]}
>         FORECAST
>       end.join("\n---\n")
>
>       MCP::Tool::Response.new(
>         [{ type: "text", text: text }],
>         structured_content: forecast
>       )
>     end
>   end
> end
> ```
>
> Each tool returns its result in two forms:
>
> * `content`, the first argument of `MCP::Tool::Response.new`, holds text for the model to read.
> * `structured_content` holds the same data as JSON that matches the tool's output schema, for applications to use directly. See [Structured Content](/specification/2026-07-28/server/tools#structured-content) in the specification.
>
> The constraints in each `input_schema`, such as `minimum: -90`, become part of the schema that clients see, and the SDK rejects a call that breaks them before your code runs.
>
> When a request to the weather service fails, the tool returns `error_response`. The client receives it as a tool result marked as an error, so the model can see what went wrong.
>
> ### Running the server
>
> Finally, initialize and run the server:
>
> ```ruby theme={null}
> server = MCP::Server.new(
>   name: "weather",
>   version: "1.0.0",
>   tools: [GetAlerts, GetForecast],
>   # The gem otherwise advertises prompts, resources and logging as well.
>   capabilities: { tools: {} }
> )
>
> transport = MCP::Server::Transports::StdioTransport.new(server)
> transport.open
> ```
>
> `capabilities` tells clients what the server offers. This one has only tools, so it lists nothing else.
>
> Your server is complete! Run `bundle exec ruby weather.rb` to start the MCP server, which will listen for messages from MCP hosts.
>
> Let's now test your server from an existing MCP host, Claude for Desktop.
>
> ## Testing your server with Claude for Desktop
>
> First, make sure you have Claude for Desktop installed. [You can install the latest version here.](https://claude.ai/download) If you already have Claude for Desktop, **make sure it's updated to the latest version.**
>
> We'll need to configure Claude for Desktop for whichever MCP servers you want to use. To do this, open your Claude for Desktop App configuration at `~/Library/Application Support/Claude/claude_desktop_config.json` in a text editor. Make sure to create the file if it doesn't exist.
>
> For example, if you have [VS Code](https://code.visualstudio.com/) installed:
>
> ```bash Linux theme={null}
> code ~/.config/Claude/claude_desktop_config.json
> ```
>
> ```bash macOS theme={null}
> code ~/Library/Application\ Support/Claude/claude_desktop_config.json
> ```
>
> ```powershell Windows theme={null}
> code $env:AppData\Claude\claude_desktop_config.json
> ```
>
> You'll then add your servers in the `mcpServers` key. The MCP UI elements will only show up in Claude for Desktop if at least one server is properly configured.
>
> In this case, we'll add our single weather server like so:
>
> ```json macOS/Linux theme={null}
> {
>   "mcpServers": {
>     "weather": {
>       "command": "bundle",
>       "args": ["exec", "ruby", "weather.rb"],
>       "cwd": "/ABSOLUTE/PATH/TO/PARENT/FOLDER/weather"
>     }
>   }
> }
> ```
>
> ```json Windows theme={null}
> {
>   "mcpServers": {
>     "weather": {
>       "command": "bundle",
>       "args": ["exec", "ruby", "weather.rb"],
>       "cwd": "C:\\ABSOLUTE\\PATH\\TO\\PARENT\\FOLDER\\weather"
>     }
>   }
> }
> ```
>
> > [!NOTE]
> >
> > Make sure you pass in the absolute path to your project directory in the `cwd` field. You can get this by running `pwd` on macOS/Linux or `cd` on Windows Command Prompt from your project directory. On Windows, remember to use double backslashes (`\\`) or forward slashes (`/`) in the JSON path.
>
> This tells Claude for Desktop:
>
> 1. There's an MCP server named "weather"
> 2. Launch it by running `bundle exec ruby weather.rb` in the specified directory
>
> Save the file, and restart **Claude for Desktop**.

> [tab] Rust
>
> Let's get started with building our weather server! [You can find the complete code for what we'll be building here.](https://github.com/modelcontextprotocol/quickstart-resources/tree/main/weather-server-rust)
>
> ### Prerequisite knowledge
>
> This quickstart assumes you have familiarity with:
>
> * Rust programming language
> * Async/await in Rust
> * LLMs like Claude
>
> ### Logging in MCP Servers
>
> When implementing MCP servers, be careful about how you handle logging:
>
> **For STDIO-based servers:** Never use `println!()` or `print!()`, as they write to standard output (stdout). Writing to stdout will corrupt the JSON-RPC messages and break your server.
>
> **For HTTP-based servers:** Standard output logging is fine since it doesn't interfere with HTTP responses.
>
> ### Best Practices
>
> * Use a logging library that writes to stderr or files, such as `tracing` or `log` in Rust.
> * Configure your logging framework to avoid stdout output.
>
> ### Quick Examples
>
> ```rust theme={null}
> // ❌ Bad (STDIO)
> println!("Processing request");
>
> // ✅ Good (STDIO)
> eprintln!("Processing request"); // writes to stderr
> ```
>
> ### System requirements
>
> * Rust 1.88 or higher installed. This is the minimum version the `rmcp` crate declares.
> * Cargo (comes with Rust installation).
>
> ### Set up your environment
>
> First, let's install Rust if you haven't already. You can install Rust from [rust-lang.org](https://www.rust-lang.org/tools/install):
>
> ```bash macOS/Linux theme={null}
> curl --proto '=https' --tlsv1.2 -sSf https://sh.rustup.rs | sh
> ```
>
> ```powershell Windows theme={null}
> # Download and run rustup-init.exe from https://rustup.rs/
> ```
>
> Verify your Rust installation:
>
> ```bash theme={null}
> rustc --version
> cargo --version
> ```
>
> Now, let's create and set up our project:
>
> ```bash macOS/Linux theme={null}
> # Create a new Rust project
> cargo new weather
> cd weather
> ```
>
> ```powershell Windows theme={null}
> # Create a new Rust project
> cargo new weather
> cd weather
> ```
>
> Update your `Cargo.toml` to add the required dependencies:
>
> ```toml Cargo.toml theme={null}
> [package]
> name = "weather"
> version = "0.1.0"
> edition = "2024"
>
> [dependencies]
> rmcp = { version = "3.4", features = ["server", "macros", "transport-io"] }
> tokio = { version = "1.53", features = ["full"] }
> reqwest = { version = "0.13", features = ["json"] }
> serde = { version = "1.0", features = ["derive"] }
> serde_json = "1.0"
> anyhow = "1.0"
> ```
>
> Now let's dive into building your server.
>
> ## Building your server
>
> ### Importing packages and constants
>
> Open `src/main.rs` and add these imports and constants at the top:
>
> ```rust theme={null}
> use anyhow::Result;
> use rmcp::{
>     ErrorData, ServerHandler, ServiceExt,
>     handler::server::{router::tool::ToolRouter, tool::schema_for_output, wrapper::Parameters},
>     model::*,
>     schemars::{self, JsonSchema},
>     tool, tool_handler, tool_router,
>     transport::stdio,
> };
> use serde::Deserialize;
> use serde::de::DeserializeOwned;
> use serde::Serialize;
>
> const NWS_API_BASE: &str = "https://api.weather.gov";
> const USER_AGENT: &str = "weather-app/1.0";
> ```
>
> The `rmcp` crate provides the Model Context Protocol SDK for Rust, with features for server implementation, procedural macros, and stdio transport. `Parameters` unwraps the arguments a client sends to a tool, `schema_for_output` builds the JSON Schema a tool advertises for its results, and `stdio` is the standard input and output transport.
>
> ### Data structures
>
> Next, let's define the data structures for deserializing responses from the National Weather Service API:
>
> ```rust theme={null}
> #[derive(Debug, Deserialize)]
> struct AlertsResponse {
>     features: Vec<AlertFeature>,
> }
>
> #[derive(Debug, Deserialize)]
> struct AlertFeature {
>     properties: AlertProperties,
> }
>
> #[derive(Debug, Deserialize)]
> struct AlertProperties {
>     event: Option<String>,
>     #[serde(rename = "areaDesc")]
>     area_desc: Option<String>,
>     severity: Option<String>,
>     description: Option<String>,
>     instruction: Option<String>,
> }
>
> #[derive(Debug, Deserialize)]
> struct PointsResponse {
>     properties: PointsProperties,
> }
>
> #[derive(Debug, Deserialize)]
> struct PointsProperties {
>     forecast: String,
> }
>
> #[derive(Debug, Deserialize)]
> struct ForecastResponse {
>     properties: ForecastProperties,
> }
>
> #[derive(Debug, Deserialize)]
> struct ForecastProperties {
>     periods: Vec<ForecastPeriod>,
> }
>
> #[derive(Debug, Deserialize)]
> struct ForecastPeriod {
>     name: String,
>     temperature: i32,
>     #[serde(rename = "temperatureUnit")]
>     temperature_unit: String,
>     #[serde(rename = "windSpeed")]
>     wind_speed: String,
>     #[serde(rename = "windDirection")]
>     wind_direction: String,
>     #[serde(rename = "detailedForecast")]
>     detailed_forecast: String,
> }
> ```
>
> Each tool also returns structured content next to its text. Define the types that describe it. Deriving `JsonSchema` lets the server advertise their shape as the tool's output schema, and the doc comments become property descriptions in that schema:
>
> ```rust theme={null}
> /// One element of `get_alerts`' structured content. Declaring `Vec<Alert>` as
> /// the output schema makes `structuredContent` a top-level JSON array rather
> /// than an object wrapping one, which revision 2026-07-28 is the first to allow.
> #[derive(Debug, Serialize, JsonSchema)]
> pub struct Alert {
>     /// The kind of weather event.
>     event: String,
>     /// The area the alert covers.
>     area: String,
>     /// How severe the event is.
>     severity: String,
>     /// What is happening.
>     description: String,
>     /// What people in the area should do.
>     instructions: String,
> }
>
> /// `get_forecast`' structured content: the object case.
> #[derive(Debug, Serialize, JsonSchema)]
> pub struct Forecast {
>     /// Latitude the forecast is for.
>     latitude: f32,
>     /// Longitude the forecast is for.
>     longitude: f32,
>     /// The forecast periods, soonest first.
>     periods: Vec<Period>,
> }
>
> #[derive(Debug, Serialize, JsonSchema)]
> pub struct Period {
>     name: String,
>     temperature: i32,
>     temperature_unit: String,
>     wind_speed: String,
>     wind_direction: String,
>     detailed_forecast: String,
> }
> ```
>
> ### Helper functions
>
> Add helper functions for making API requests, formatting text, and building a tool result that carries both text and structured content:
>
> ```rust theme={null}
> async fn make_nws_request<T: DeserializeOwned>(url: &str) -> Result<T> {
>     let client = reqwest::Client::new();
>     let rsp = client
>         .get(url)
>         .header(reqwest::header::USER_AGENT, USER_AGENT)
>         .header(reqwest::header::ACCEPT, "application/geo+json")
>         .send()
>         .await?
>         .error_for_status()?;
>     Ok(rsp.json::<T>().await?)
> }
>
> fn format_alert(alert: &Alert) -> String {
>     format!(
>         "Event: {}\nArea: {}\nSeverity: {}\nDescription: {}\nInstructions: {}",
>         alert.event, alert.area, alert.severity, alert.description, alert.instructions
>     )
> }
>
> fn format_period(period: &Period) -> String {
>     format!(
>         "{}:\nTemperature: {}°{}\nWind: {} {}\nForecast: {}",
>         period.name,
>         period.temperature,
>         period.temperature_unit,
>         period.wind_speed,
>         period.wind_direction,
>         period.detailed_forecast
>     )
> }
>
> /// Build a result carrying both channels.
> fn dual_channel_result(
>     text: String,
>     structured: impl Serialize,
> ) -> Result<CallToolResult, ErrorData> {
>     let value = serde_json::to_value(structured).map_err(|e| {
>         ErrorData::internal_error(format!("failed to serialize structured content: {e}"), None)
>     })?;
>     let mut result = CallToolResult::success(vec![ContentBlock::text(text)]);
>     result.structured_content = Some(value);
>     Ok(result)
> }
> ```
>
> `dual_channel_result` builds a `CallToolResult` whose `content` holds the human-readable text and whose `structured_content` holds the JSON that matches the tool's output schema.
>
> ### Implementing the Weather server and tools
>
> Now define the request types that MCP clients will send:
>
> ```rust theme={null}
> #[derive(serde::Deserialize, JsonSchema)]
> pub struct MCPForecastRequest {
>     /// Latitude of the location.
>     latitude: f32,
>     /// Longitude of the location.
>     longitude: f32,
> }
>
> #[derive(serde::Deserialize, JsonSchema)]
> pub struct MCPAlertRequest {
>     /// Two-letter US state code (e.g. CA, NY).
>     state: String,
> }
> ```
>
> Now let's implement the main Weather server struct with the tool handlers:
>
> ```rust theme={null}
> #[derive(Clone)]
> pub struct Weather {
>     tool_router: ToolRouter<Weather>,
> }
>
> #[tool_router(router = tool_router)]
> impl Weather {
>     fn new() -> Self {
>         Self {
>             tool_router: Self::tool_router(),
>         }
>     }
>
>     #[tool(
>         description = "Get weather alerts for a US state.",
>         output_schema = schema_for_output::<Vec<Alert>>()
>     )]
>     async fn get_alerts(
>         &self,
>         Parameters(MCPAlertRequest { state }): Parameters<MCPAlertRequest>,
>     ) -> Result<CallToolResult, ErrorData> {
>         let state = state.to_uppercase();
>         let url = format!("{NWS_API_BASE}/alerts/active/area/{state}");
>
>         let Ok(data) = make_nws_request::<AlertsResponse>(&url).await else {
>             return Ok(CallToolResult::error(vec![ContentBlock::text(format!(
>                 "Unable to fetch alerts for {state}."
>             ))]));
>         };
>
>         // An empty result is an empty array, not an error.
>         let alerts: Vec<Alert> = data
>             .features
>             .into_iter()
>             .map(|feature| {
>                 let props = feature.properties;
>                 Alert {
>                     event: props.event.unwrap_or_else(|| "Unknown".into()),
>                     area: props.area_desc.unwrap_or_else(|| "Unknown".into()),
>                     severity: props.severity.unwrap_or_else(|| "Unknown".into()),
>                     description: props
>                         .description
>                         .unwrap_or_else(|| "No description available".into()),
>                     instructions: props
>                         .instruction
>                         .unwrap_or_else(|| "No specific instructions provided".into()),
>                 }
>             })
>             .collect();
>
>         let text = if alerts.is_empty() {
>             "No active alerts for this state.".to_string()
>         } else {
>             alerts
>                 .iter()
>                 .map(format_alert)
>                 .collect::<Vec<_>>()
>                 .join("\n---\n")
>         };
>
>         dual_channel_result(text, &alerts)
>     }
>
>     #[tool(
>         description = "Get weather forecast for a location.",
>         output_schema = schema_for_output::<Forecast>()
>     )]
>     async fn get_forecast(
>         &self,
>         Parameters(MCPForecastRequest {
>             latitude,
>             longitude,
>         }): Parameters<MCPForecastRequest>,
>     ) -> Result<CallToolResult, ErrorData> {
>         let points_url = format!("{NWS_API_BASE}/points/{latitude},{longitude}");
>         let Ok(points_data) = make_nws_request::<PointsResponse>(&points_url).await else {
>             return Ok(CallToolResult::error(vec![ContentBlock::text(
>                 "Unable to fetch forecast data for this location.",
>             )]));
>         };
>
>         let forecast_url = points_data.properties.forecast;
>         let Ok(forecast_data) = make_nws_request::<ForecastResponse>(&forecast_url).await else {
>             return Ok(CallToolResult::error(vec![ContentBlock::text(
>                 "Unable to fetch detailed forecast.",
>             )]));
>         };
>
>         let forecast = Forecast {
>             latitude,
>             longitude,
>             periods: forecast_data
>                 .properties
>                 .periods
>                 .into_iter()
>                 .take(5) // Next 5 periods only
>                 .map(|p| Period {
>                     name: p.name,
>                     temperature: p.temperature,
>                     temperature_unit: p.temperature_unit,
>                     wind_speed: p.wind_speed,
>                     wind_direction: p.wind_direction,
>                     detailed_forecast: p.detailed_forecast,
>                 })
>                 .collect(),
>         };
>
>         let text = forecast
>             .periods
>             .iter()
>             .map(format_period)
>             .collect::<Vec<_>>()
>             .join("\n---\n");
>
>         dual_channel_result(text, &forecast)
>     }
> }
> ```
>
> The `#[tool_router]` macro automatically generates the routing logic, and the `#[tool]` attribute marks methods as MCP tools. Each tool declares an `output_schema` and returns `Result<CallToolResult, ErrorData>`. A failed request to the weather service is reported with `CallToolResult::error`, which the client receives as a tool failure.
>
> ### Implementing the ServerHandler
>
> Implement the `ServerHandler` trait to declare the server's name, version, and capabilities:
>
> ```rust theme={null}
> #[tool_handler(router = self.tool_router)]
> impl ServerHandler for Weather {
>     fn get_info(&self) -> ServerConfig {
>         let mut info = ServerConfig::default();
>         // Without this the server reports rmcp's own crate name and version
>         // rather than its own.
>         info.server_info = Implementation::new("weather", "1.0.0");
>         info.capabilities = ServerCapabilities::builder().enable_tools().build();
>         info
>     }
> }
> ```
>
> `get_info` returns a `ServerConfig`. Setting `server_info` makes the server report its own name and version instead of those of the `rmcp` crate.
>
> ### Running the server
>
> Finally, implement the main function to run the server with stdio transport:
>
> ```rust theme={null}
> #[tokio::main]
> async fn main() -> Result<()> {
>     let service = Weather::new().serve(stdio()).await?;
>     service.waiting().await?;
>     Ok(())
> }
> ```
>
> Build your server with:
>
> ```bash theme={null}
> cargo build --release
> ```
>
> The compiled binary will be in `target/release/weather`.
>
> Let's now test your server from an existing MCP host, Claude for Desktop.
>
> ## Testing your server with Claude for Desktop
>
> First, make sure you have Claude for Desktop installed. [You can install the latest version here.](https://claude.ai/download) If you already have Claude for Desktop, **make sure it's updated to the latest version.**
>
> We'll need to configure Claude for Desktop for whichever MCP servers you want to use. To do this, open your Claude for Desktop App configuration at `~/Library/Application Support/Claude/claude_desktop_config.json` in a text editor. Make sure to create the file if it doesn't exist.
>
> For example, if you have [VS Code](https://code.visualstudio.com/) installed:
>
> ```bash Linux theme={null}
> code ~/.config/Claude/claude_desktop_config.json
> ```
>
> ```bash macOS theme={null}
> code ~/Library/Application\ Support/Claude/claude_desktop_config.json
> ```
>
> ```powershell Windows theme={null}
> code $env:AppData\Claude\claude_desktop_config.json
> ```
>
> You'll then add your servers in the `mcpServers` key. The MCP UI elements will only show up in Claude for Desktop if at least one server is properly configured.
>
> In this case, we'll add our single weather server like so:
>
> ```json macOS/Linux theme={null}
> {
>   "mcpServers": {
>     "weather": {
>       "command": "/ABSOLUTE/PATH/TO/PARENT/FOLDER/weather/target/release/weather"
>     }
>   }
> }
> ```
>
> ```json Windows theme={null}
> {
>   "mcpServers": {
>     "weather": {
>       "command": "C:\\ABSOLUTE\\PATH\\TO\\PARENT\\FOLDER\\weather\\target\\release\\weather.exe"
>     }
>   }
> }
> ```
>
> > [!NOTE]
> >
> > Make sure you pass in the absolute path to your compiled binary. You can get this by running `pwd` on macOS/Linux or `cd` on Windows Command Prompt from your project directory. On Windows, remember to use double backslashes (`\\`) or forward slashes (`/`) in the JSON path, and add the `.exe` extension.
>
> This tells Claude for Desktop:
>
> 1. There's an MCP server named "weather"
> 2. Launch it by running the compiled binary at the specified path
>
> Save the file, and restart **Claude for Desktop**.

> [tab] Go
>
> Let's get started with building our weather server! [You can find the complete code for what we'll be building here.](https://github.com/modelcontextprotocol/quickstart-resources/tree/main/weather-server-go)
>
> ### Prerequisite knowledge
>
> This quickstart assumes you have familiarity with:
>
> * Go
> * LLMs like Claude
>
> ### Logging in MCP Servers
>
> When implementing MCP servers, be careful about how you handle logging:
>
> **For STDIO-based servers:** Never use `fmt.Println()` or `fmt.Printf()`, as they write to standard output (stdout). Writing to stdout will corrupt the JSON-RPC messages and break your server.
>
> **For HTTP-based servers:** Standard output logging is fine since it doesn't interfere with HTTP responses.
>
> ### Best Practices
>
> * Use `log.Println()` (which defaults to stderr) or a logging library that writes to stderr or files.
> * Use `fmt.Fprintf(os.Stderr, ...)` to write to stderr explicitly.
>
> ### Quick Examples
>
> ```go theme={null}
> // ❌ Bad (STDIO)
> fmt.Println("Processing request")
>
> // ✅ Good (STDIO)
> log.Println("Processing request") // defaults to stderr
>
> // ✅ Good (STDIO)
> fmt.Fprintln(os.Stderr, "Processing request")
> ```
>
> ### System requirements
>
> * Go 1.25 or higher installed.
>
> ### Set up your environment
>
> First, let's install Go if you haven't already. You can download and install Go from [go.dev](https://go.dev/dl/).
>
> Verify your Go installation:
>
> ```bash theme={null}
> go version
> ```
>
> Now, let's create and set up our project:
>
> ```bash macOS/Linux theme={null}
> # Create a new directory for our project
> mkdir weather
> cd weather
>
> # Initialize Go module
> go mod init weather
>
> # Install dependencies
> go get github.com/modelcontextprotocol/go-sdk/mcp
>
> # Create our server file
> touch main.go
> ```
>
> ```powershell Windows theme={null}
> # Create a new directory for our project
> md weather
> cd weather
>
> # Initialize Go module
> go mod init weather
>
> # Install dependencies
> go get github.com/modelcontextprotocol/go-sdk/mcp
>
> # Create our server file
> new-item main.go
> ```
>
> Now let's dive into building your server.
>
> ## Building your server
>
> ### Importing packages and constants
>
> Add these to the top of your `main.go`:
>
> ```go theme={null}
> package main
>
> import (
> 	"cmp"
> 	"context"
> 	"encoding/json"
> 	"fmt"
> 	"io"
> 	"log"
> 	"net/http"
> 	"strings"
>
> 	"github.com/modelcontextprotocol/go-sdk/mcp"
> )
>
> const (
> 	NWSAPIBase = "https://api.weather.gov"
> 	UserAgent  = "weather-app/1.0"
> )
> ```
>
> ### Data structures
>
> Next, let's define the data structures used by our tools:
>
> ```go theme={null}
> type PointsResponse struct {
> 	Properties struct {
> 		Forecast string `json:"forecast"`
> 	} `json:"properties"`
> }
>
> type ForecastResponse struct {
> 	Properties struct {
> 		Periods []ForecastPeriod `json:"periods"`
> 	} `json:"properties"`
> }
>
> type ForecastPeriod struct {
> 	Name             string `json:"name"`
> 	Temperature      int    `json:"temperature"`
> 	TemperatureUnit  string `json:"temperatureUnit"`
> 	WindSpeed        string `json:"windSpeed"`
> 	WindDirection    string `json:"windDirection"`
> 	DetailedForecast string `json:"detailedForecast"`
> }
>
> type AlertsResponse struct {
> 	Features []AlertFeature `json:"features"`
> }
>
> type AlertFeature struct {
> 	Properties AlertProperties `json:"properties"`
> }
>
> type AlertProperties struct {
> 	Event       string `json:"event"`
> 	AreaDesc    string `json:"areaDesc"`
> 	Severity    string `json:"severity"`
> 	Description string `json:"description"`
> 	Instruction string `json:"instruction"`
> }
>
> type ForecastInput struct {
> 	Latitude  float64 `json:"latitude" jsonschema:"Latitude of the location"`
> 	Longitude float64 `json:"longitude" jsonschema:"Longitude of the location"`
> }
>
> type AlertsInput struct {
> 	State string `json:"state" jsonschema:"Two-letter US state code (e.g. CA, NY)"`
> }
> ```
>
> ### Helper functions
>
> Next, let's add our helper functions for querying and formatting the data from the National Weather Service API:
>
> ```go theme={null}
> func makeNWSRequest[T any](ctx context.Context, url string) (*T, error) {
> 	req, err := http.NewRequestWithContext(ctx, http.MethodGet, url, nil)
> 	if err != nil {
> 		return nil, fmt.Errorf("failed to create request: %w", err)
> 	}
>
> 	req.Header.Set("User-Agent", UserAgent)
> 	req.Header.Set("Accept", "application/geo+json")
>
> 	client := http.DefaultClient
> 	resp, err := client.Do(req)
> 	if err != nil {
> 		return nil, fmt.Errorf("failed to make request to %s: %w", url, err)
> 	}
> 	defer resp.Body.Close()
>
> 	if resp.StatusCode != http.StatusOK {
> 		body, _ := io.ReadAll(resp.Body)
> 		return nil, fmt.Errorf("HTTP error %d: %s", resp.StatusCode, string(body))
> 	}
>
> 	var result T
> 	if err := json.NewDecoder(resp.Body).Decode(&result); err != nil {
> 		return nil, fmt.Errorf("failed to decode response: %w", err)
> 	}
>
> 	return &result, nil
> }
>
> func formatAlert(alert AlertFeature) string {
> 	props := alert.Properties
> 	event := cmp.Or(props.Event, "Unknown")
> 	areaDesc := cmp.Or(props.AreaDesc, "Unknown")
> 	severity := cmp.Or(props.Severity, "Unknown")
> 	description := cmp.Or(props.Description, "No description available")
> 	instruction := cmp.Or(props.Instruction, "No specific instructions provided")
>
> 	return fmt.Sprintf(`
> Event: %s
> Area: %s
> Severity: %s
> Description: %s
> Instructions: %s
> `, event, areaDesc, severity, description, instruction)
> }
>
> func formatPeriod(period ForecastPeriod) string {
> 	return fmt.Sprintf(`
> %s:
> Temperature: %d°%s
> Wind: %s %s
> Forecast: %s
> `, period.Name, period.Temperature, period.TemperatureUnit,
> 		period.WindSpeed, period.WindDirection, period.DetailedForecast)
> }
> ```
>
> ### Implementing tool execution
>
> The tool execution handler is responsible for actually executing the logic of each tool. Let's add it:
>
> ```go theme={null}
> func getForecast(ctx context.Context, req *mcp.CallToolRequest, input ForecastInput) (
> 	*mcp.CallToolResult, any, error,
> ) {
> 	// Get points data
> 	pointsURL := fmt.Sprintf("%s/points/%f,%f", NWSAPIBase, input.Latitude, input.Longitude)
> 	pointsData, err := makeNWSRequest[PointsResponse](ctx, pointsURL)
> 	if err != nil {
> 		return &mcp.CallToolResult{
> 			Content: []mcp.Content{
> 				&mcp.TextContent{Text: "Unable to fetch forecast data for this location."},
> 			},
> 			IsError: true,
> 		}, nil, nil
> 	}
>
> 	// Get forecast data
> 	forecastURL := pointsData.Properties.Forecast
> 	if forecastURL == "" {
> 		return &mcp.CallToolResult{
> 			Content: []mcp.Content{
> 				&mcp.TextContent{Text: "Unable to fetch forecast URL."},
> 			},
> 			IsError: true,
> 		}, nil, nil
> 	}
>
> 	forecastData, err := makeNWSRequest[ForecastResponse](ctx, forecastURL)
> 	if err != nil {
> 		return &mcp.CallToolResult{
> 			Content: []mcp.Content{
> 				&mcp.TextContent{Text: "Unable to fetch detailed forecast."},
> 			},
> 			IsError: true,
> 		}, nil, nil
> 	}
>
> 	// Format the periods
> 	periods := forecastData.Properties.Periods
> 	if len(periods) == 0 {
> 		return &mcp.CallToolResult{
> 			Content: []mcp.Content{
> 				&mcp.TextContent{Text: "No forecast periods available."},
> 			},
> 			IsError: true,
> 		}, nil, nil
> 	}
>
> 	// Show next 5 periods
> 	var forecasts []string
> 	for i := range min(5, len(periods)) {
> 		forecasts = append(forecasts, formatPeriod(periods[i]))
> 	}
>
> 	result := strings.Join(forecasts, "\n---\n")
>
> 	return &mcp.CallToolResult{
> 		Content: []mcp.Content{
> 			&mcp.TextContent{Text: result},
> 		},
> 	}, nil, nil
> }
>
> func getAlerts(ctx context.Context, req *mcp.CallToolRequest, input AlertsInput) (
> 	*mcp.CallToolResult, any, error,
> ) {
> 	// Build alerts URL
> 	stateCode := strings.ToUpper(input.State)
> 	alertsURL := fmt.Sprintf("%s/alerts/active/area/%s", NWSAPIBase, stateCode)
>
> 	alertsData, err := makeNWSRequest[AlertsResponse](ctx, alertsURL)
> 	if err != nil {
> 		return &mcp.CallToolResult{
> 			Content: []mcp.Content{
> 				&mcp.TextContent{Text: "Unable to fetch alerts."},
> 			},
> 			IsError: true,
> 		}, nil, nil
> 	}
>
> 	// Check if there are any alerts
> 	if len(alertsData.Features) == 0 {
> 		return &mcp.CallToolResult{
> 			Content: []mcp.Content{
> 				&mcp.TextContent{Text: "No active alerts for this state."},
> 			},
> 		}, nil, nil
> 	}
>
> 	// Format alerts
> 	var alerts []string
> 	for _, feature := range alertsData.Features {
> 		alerts = append(alerts, formatAlert(feature))
> 	}
>
> 	result := strings.Join(alerts, "\n---\n")
>
> 	return &mcp.CallToolResult{
> 		Content: []mcp.Content{
> 			&mcp.TextContent{Text: result},
> 		},
> 	}, nil, nil
> }
> ```
>
> ### Running the server
>
> Finally, implement the main function to run the server:
>
> ```go theme={null}
> func main() {
> 	// Create MCP server
> 	server := mcp.NewServer(&mcp.Implementation{
> 		Name:    "weather",
> 		Version: "1.0.0",
> 	}, nil)
>
> 	// Add get_forecast tool
> 	mcp.AddTool(server, &mcp.Tool{
> 		Name:        "get_forecast",
> 		Description: "Get weather forecast for a location",
> 	}, getForecast)
>
> 	// Add get_alerts tool
> 	mcp.AddTool(server, &mcp.Tool{
> 		Name:        "get_alerts",
> 		Description: "Get weather alerts for a US state",
> 	}, getAlerts)
>
> 	// Run server on stdio transport
> 	if err := server.Run(context.Background(), &mcp.StdioTransport{}); err != nil {
> 		log.Fatal(err)
> 	}
> }
> ```
>
> Build your server with:
>
> ```bash theme={null}
> go build -o weather .
> ```
>
> The compiled binary will be in `./weather`.
>
> Let's now test your server from an existing MCP host, Claude for Desktop.
>
> ## Testing your server with Claude for Desktop
>
> First, make sure you have Claude for Desktop installed. [You can install the latest version here.](https://claude.ai/download) If you already have Claude for Desktop, **make sure it's updated to the latest version.**
>
> We'll need to configure Claude for Desktop for whichever MCP servers you want to use. To do this, open your Claude for Desktop App configuration at `~/Library/Application Support/Claude/claude_desktop_config.json` in a text editor. Make sure to create the file if it doesn't exist.
>
> For example, if you have [VS Code](https://code.visualstudio.com/) installed:
>
> ```bash Linux theme={null}
> code ~/.config/Claude/claude_desktop_config.json
> ```
>
> ```bash macOS theme={null}
> code ~/Library/Application\ Support/Claude/claude_desktop_config.json
> ```
>
> ```powershell Windows theme={null}
> code $env:AppData\Claude\claude_desktop_config.json
> ```
>
> You'll then add your servers in the `mcpServers` key. The MCP UI elements will only show up in Claude for Desktop if at least one server is properly configured.
>
> In this case, we'll add our single weather server like so:
>
> ```json macOS/Linux theme={null}
> {
>   "mcpServers": {
>     "weather": {
>       "command": "/ABSOLUTE/PATH/TO/PARENT/FOLDER/weather/weather"
>     }
>   }
> }
> ```
>
> ```json Windows theme={null}
> {
>   "mcpServers": {
>     "weather": {
>       "command": "C:\\ABSOLUTE\\PATH\\TO\\PARENT\\FOLDER\\weather\\weather.exe"
>     }
>   }
> }
> ```
>
> > [!NOTE]
> >
> > Make sure you pass in the absolute path to your compiled binary. You can get this by running `pwd` on macOS/Linux or `cd` on Windows Command Prompt from your project directory. On Windows, remember to use double backslashes (`\\`) or forward slashes (`/`) in the JSON path, and add the `.exe` extension.
>
> This tells Claude for Desktop:
>
> 1. There's an MCP server named "weather"
> 2. Launch it by running the compiled binary at the specified path
>
> Save the file, and restart **Claude for Desktop**.

> [tab] Java
>
> > [!NOTE]
> >
> > This server uses MCP protocol version 2025-11-25, as supported by the latest stable release of the Java SDK. Clients that also support that version can connect to it, but clients that support only 2026-07-28 cannot. See [backward compatibility](/specification/2026-07-28/basic/versioning#backward-compatibility-with-initialization-based-versions).
>
> > [!NOTE]
> >
> > This is a quickstart demo based on Spring AI MCP auto-configuration and boot starters.
> > To learn how to create sync and async MCP Servers, manually, consult the [Java SDK Server](https://java.sdk.modelcontextprotocol.io/) documentation.
>
> Let's get started with building our weather server!
> [You can find the complete code for what we'll be building here.](https://github.com/spring-projects/spring-ai-examples/tree/main/model-context-protocol/weather/starter-stdio-server)
>
> For more information, see the [MCP Server Boot Starter](https://docs.spring.io/spring-ai/reference/api/mcp/mcp-server-boot-starter-docs.html) reference documentation.
> For manual MCP Server implementation, refer to the [MCP Server Java SDK documentation](https://java.sdk.modelcontextprotocol.io/).
>
> ### Logging in MCP Servers
>
> When implementing MCP servers, be careful about how you handle logging:
>
> **For STDIO-based servers:** Never use `System.out.println()` or `System.out.print()`, as they write to standard output (stdout). Writing to stdout will corrupt the JSON-RPC messages and break your server.
>
> **For HTTP-based servers:** Standard output logging is fine since it doesn't interfere with HTTP responses.
>
> ### Best Practices
>
> * Use a logging library that writes to stderr or files.
> * Ensure any configured logging library will not write to stdout.
>
> ### System requirements
>
> * Java 17 or higher installed.
> * [Spring Boot 4.1.x](https://docs.spring.io/spring-boot/installing.html) or higher
>
> ### Set up your environment
>
> Use the [Spring Initializer](https://start.spring.io/) to bootstrap the project.
>
> You will need to add the following dependencies:
>
> ```xml Maven theme={null}
> <dependencies>
>       <dependency>
>           <groupId>org.springframework.ai</groupId>
>           <artifactId>spring-ai-starter-mcp-server</artifactId>
>       </dependency>
>
>       <dependency>
>           <groupId>org.springframework</groupId>
>           <artifactId>spring-web</artifactId>
>       </dependency>
> </dependencies>
> ```
>
> ```groovy Gradle theme={null}
> dependencies {
>   implementation "org.springframework.ai:spring-ai-starter-mcp-server"
>   implementation "org.springframework:spring-web"
> }
> ```
>
> Then configure your application by setting the application properties:
>
> ```bash application.properties theme={null}
> spring.main.bannerMode=off
> logging.pattern.console=
> ```
>
> ```yaml application.yml theme={null}
> logging:
>   pattern:
>     console:
> spring:
>   main:
>     banner-mode: off
> ```
>
> The [Server Configuration Properties](https://docs.spring.io/spring-ai/reference/api/mcp/mcp-server-boot-starter-docs.html#_configuration_properties) documents all available properties.
>
> Now let's dive into building your server.
>
> ## Building your server
>
> ### Weather Service
>
> Let's implement a [WeatherService.java](https://github.com/spring-projects/spring-ai-examples/blob/main/model-context-protocol/weather/starter-stdio-server/src/main/java/org/springframework/ai/mcp/sample/server/WeatherService.java) that uses a REST client to query the data from the National Weather Service API:
>
> ```java theme={null}
> @Service
> public class WeatherService {
>
> 	private final RestClient restClient;
>
> 	public WeatherService() {
> 		this.restClient = RestClient.builder()
> 			.baseUrl("https://api.weather.gov")
> 			.defaultHeader("Accept", "application/geo+json")
> 			.defaultHeader("User-Agent", "WeatherApiClient/1.0 (your@email.com)")
> 			.build();
> 	}
>
>   @Tool(description = "Get weather forecast for a specific latitude/longitude")
>   public String getWeatherForecastByLocation(
>       double latitude,   // Latitude coordinate
>       double longitude   // Longitude coordinate
>   ) {
>       // Returns detailed forecast including:
>       // - Temperature and unit
>       // - Wind speed and direction
>       // - Detailed forecast description
>   }
>
>   @Tool(description = "Get weather alerts for a US state")
>   public String getAlerts(
>       @ToolParam(description = "Two-letter US state code (e.g. CA, NY)") String state
>   ) {
>       // Returns active alerts including:
>       // - Event type
>       // - Affected area
>       // - Severity
>       // - Description
>       // - Safety instructions
>   }
>
>   // ......
> }
> ```
>
> The `@Service` annotation will auto-register the service in your application context.
> The Spring AI `@Tool` annotation makes it easy to create and maintain MCP tools.
>
> The auto-configuration will automatically register these tools with the MCP server.
>
> ### Create your Boot Application
>
> ```java theme={null}
> @SpringBootApplication
> public class McpServerApplication {
>
> 	public static void main(String[] args) {
> 		SpringApplication.run(McpServerApplication.class, args);
> 	}
>
> 	@Bean
> 	public ToolCallbackProvider weatherTools(WeatherService weatherService) {
> 		return  MethodToolCallbackProvider.builder().toolObjects(weatherService).build();
> 	}
> }
> ```
>
> Uses the `MethodToolCallbackProvider` utils to convert the `@Tool` methods into actionable callbacks used by the MCP server.
>
> ### Running the server
>
> Finally, let's build the server:
>
> ```bash theme={null}
> ./mvnw clean install
> ```
>
> This will generate an `mcp-weather-stdio-server-0.0.1-SNAPSHOT.jar` file within the `target` folder.
>
> Let's now test your server from an existing MCP host, Claude for Desktop.
>
> ## Testing your server with Claude for Desktop
>
> First, make sure you have Claude for Desktop installed.
> [You can install the latest version here.](https://claude.ai/download) If you already have Claude for Desktop, **make sure it's updated to the latest version.**
>
> We'll need to configure Claude for Desktop for whichever MCP servers you want to use.
> To do this, open your Claude for Desktop App configuration at `~/Library/Application Support/Claude/claude_desktop_config.json` in a text editor.
> Make sure to create the file if it doesn't exist.
>
> For example, if you have [VS Code](https://code.visualstudio.com/) installed:
>
> ```bash Linux theme={null}
> code ~/.config/Claude/claude_desktop_config.json
> ```
>
> ```bash macOS theme={null}
> code ~/Library/Application\ Support/Claude/claude_desktop_config.json
> ```
>
> ```powershell Windows theme={null}
> code $env:AppData\Claude\claude_desktop_config.json
> ```
>
> You'll then add your servers in the `mcpServers` key.
> The MCP UI elements will only show up in Claude for Desktop if at least one server is properly configured.
>
> In this case, we'll add our single weather server like so:
>
> ```json macOS/Linux theme={null}
> {
>   "mcpServers": {
>     "spring-ai-mcp-weather": {
>       "command": "java",
>       "args": [
>         "-Dspring.ai.mcp.server.stdio=true",
>         "-jar",
>         "/ABSOLUTE/PATH/TO/PARENT/FOLDER/mcp-weather-stdio-server-0.0.1-SNAPSHOT.jar"
>       ]
>     }
>   }
> }
> ```
>
> ```json Windows theme={null}
> {
>   "mcpServers": {
>     "spring-ai-mcp-weather": {
>       "command": "java",
>       "args": [
>         "-Dspring.ai.mcp.server.stdio=true",
>         "-jar",
>         "C:\\ABSOLUTE\\PATH\\TO\\PARENT\\FOLDER\\mcp-weather-stdio-server-0.0.1-SNAPSHOT.jar"
>       ]
>     }
>   }
> }
> ```
>
> > [!NOTE]
> >
> > Make sure you pass in the absolute path to your server.
>
> This tells Claude for Desktop:
>
> 1. There's an MCP server named "spring-ai-mcp-weather"
> 2. To launch it by running `java -Dspring.ai.mcp.server.stdio=true -jar /ABSOLUTE/PATH/TO/PARENT/FOLDER/mcp-weather-stdio-server-0.0.1-SNAPSHOT.jar`
>
> Save the file, and restart **Claude for Desktop**.
>
> ## Testing your server with Java client
>
> ### Create an MCP Client manually
>
> Use the `McpClient` to connect to the server:
>
> ```java theme={null}
> var stdioParams = ServerParameters.builder("java")
>   .args("-Dspring.ai.mcp.server.stdio=true", "-jar", "/ABSOLUTE/PATH/TO/PARENT/FOLDER/mcp-weather-stdio-server-0.0.1-SNAPSHOT.jar")
>   .build();
>
> var stdioTransport = new StdioClientTransport(stdioParams, McpJsonDefaults.getMapper());
>
> var mcpClient = McpClient.sync(stdioTransport).build();
>
> mcpClient.initialize();
>
> ListToolsResult toolsList = mcpClient.listTools();
>
> CallToolResult weather = mcpClient.callTool(
>   new CallToolRequest("getWeatherForecastByLocation",
>       Map.of("latitude", 47.6062, "longitude", -122.3321)));
>
> CallToolResult alert = mcpClient.callTool(
>   new CallToolRequest("getAlerts", Map.of("state", "NY")));
>
> mcpClient.closeGracefully();
> ```
>
> ### Use MCP Client Boot Starter
>
> Create a new boot starter application using the `spring-ai-starter-mcp-client` dependency:
>
> ```xml theme={null}
> <dependency>
>     <groupId>org.springframework.ai</groupId>
>     <artifactId>spring-ai-starter-mcp-client</artifactId>
> </dependency>
> ```
>
> and set the `spring.ai.mcp.client.stdio.servers-configuration` property to point to your `claude_desktop_config.json`.
> You can reuse the existing Anthropic Desktop configuration:
>
> ```properties theme={null}
> spring.ai.mcp.client.stdio.servers-configuration=file:PATH/TO/claude_desktop_config.json
> ```
>
> When you start your client application, the auto-configuration will automatically create MCP clients from the claude_desktop_config.json.
>
> For more information, see the [MCP Client Boot Starters](https://docs.spring.io/spring-ai/reference/api/mcp/mcp-client-boot-starter-docs.html) reference documentation.
>
> ## More Java MCP Server examples
>
> The [starter-webflux-server](https://github.com/spring-projects/spring-ai-examples/tree/main/model-context-protocol/weather/starter-webflux-server) demonstrates how to create an HTTP-based MCP server with the WebFlux starter.
> Set the `spring.ai.mcp.server.protocol=STREAMABLE` property to serve it over Streamable HTTP.
> It showcases how to define and register MCP Tools, Resources, and Prompts, using the Spring Boot's auto-configuration capabilities.

> [tab] Kotlin
>
> > [!NOTE]
> >
> > This server uses MCP protocol version 2025-11-25, as supported by the latest stable release of the Kotlin SDK. Clients that also support that version can connect to it, but clients that support only 2026-07-28 cannot. See [backward compatibility](/specification/2026-07-28/basic/versioning#backward-compatibility-with-initialization-based-versions).
>
> Let's get started with building our weather server! [You can find the complete code for what we'll be building here.](https://github.com/modelcontextprotocol/kotlin-sdk/tree/main/samples/weather-stdio-server)
>
> ### Prerequisite knowledge
>
> This quickstart assumes you have familiarity with:
>
> * Kotlin
> * LLMs like Claude
>
> ### Logging in MCP Servers
>
> When implementing MCP servers, be careful about how you handle logging:
>
> **For STDIO-based servers:** Never use `println()`, as it writes to standard output (stdout) by default. Writing to stdout will corrupt the JSON-RPC messages and break your server.
>
> **For HTTP-based servers:** Standard output logging is fine since it doesn't interfere with HTTP responses.
>
> ### Best Practices
>
> * Use a logging library that writes to stderr or files.
>
> ### System requirements
>
> * JDK 17 or higher installed.
>
> ### Set up your environment
>
> First, let's install `java` and `gradle` if you haven't already.
> You can download `java` from [official Oracle JDK website](https://www.oracle.com/java/technologies/downloads/).
> Verify your `java` installation:
>
> ```bash theme={null}
> java --version
> ```
>
> Now, let's create and set up your project:
>
> ```bash macOS/Linux theme={null}
> # Create a new directory for our project
> mkdir weather
> cd weather
>
> # Initialize a new kotlin project
> gradle init
> ```
>
> ```powershell Windows theme={null}
> # Create a new directory for our project
> md weather
> cd weather
>
> # Initialize a new kotlin project
> gradle init
> ```
>
> After running `gradle init`, select **Application** as the project type, **Kotlin** as the programming language.
>
> Alternatively, you can create a Kotlin application using the [IntelliJ IDEA project wizard](https://kotlinlang.org/docs/jvm-get-started.html).
>
> After creating the project, replace the contents of your `build.gradle.kts` with:
>
> ```kotlin build.gradle.kts theme={null}
> // Check latest versions at https://github.com/modelcontextprotocol/kotlin-sdk/releases
> val mcpVersion = "0.16.0"
> val ktorVersion = "3.2.3"
> val slf4jVersion = "2.0.17"
>
> plugins {
>     kotlin("jvm") version "2.3.20"
>     kotlin("plugin.serialization") version "2.3.20"
>     id("com.gradleup.shadow") version "8.3.9"
>     application
> }
>
> repositories {
>     mavenCentral()
> }
>
> application {
>     mainClass.set("MainKt")
> }
>
> dependencies {
>     implementation("io.modelcontextprotocol:kotlin-sdk:$mcpVersion")
>     implementation("io.ktor:ktor-client-content-negotiation:$ktorVersion")
>     implementation("io.ktor:ktor-serialization-kotlinx-json:$ktorVersion")
>     implementation("io.ktor:ktor-client-cio:$ktorVersion")
>     implementation("org.slf4j:slf4j-simple:$slf4jVersion")
> }
> ```
>
> Verify that everything is set up correctly:
>
> ```bash theme={null}
> ./gradlew build
> ```
>
> Now let's dive into building your server.
>
> ## Building your server
>
> ### Setting up the instance
>
> Add a server initialization function:
>
> ```kotlin theme={null}
> fun runMcpServer() {
>     val server = Server(
>         Implementation(
>             name = "weather",
>             version = "1.0.0",
>         ),
>         ServerOptions(
>             capabilities = ServerCapabilities(tools = ServerCapabilities.Tools(listChanged = true)),
>         ),
>     )
>
>     // register tools on server here
>
>     val transport = StdioServerTransport(
>         System.`in`.asInput(),
>         System.out.asSink().buffered(),
>     )
>
>     runBlocking {
>         val session = server.createSession(transport)
>         val done = Job()
>         session.onClose {
>             done.complete()
>         }
>         done.join()
>     }
> }
> ```
>
> ### Weather API helper functions
>
> Next, let's add functions and data classes for querying and converting responses from the National Weather Service API:
>
> ```kotlin theme={null}
> val httpClient = HttpClient(CIO) {
>     defaultRequest {
>         url("https://api.weather.gov")
>         headers {
>             append("Accept", "application/geo+json")
>             append("User-Agent", "WeatherApiClient/1.0")
>         }
>         contentType(ContentType.Application.Json)
>     }
>     install(ContentNegotiation) {
>         json(Json { ignoreUnknownKeys = true })
>     }
> }
>
> // Extension function to fetch weather alerts for a given state
> suspend fun HttpClient.getAlerts(state: String): List<String> {
>     val alerts = this.get("/alerts/active/area/${state.uppercase()}").body<AlertsResponse>()
>     return alerts.features.map { feature ->
>         """
>             Event: ${feature.properties.event}
>             Area: ${feature.properties.areaDesc}
>             Severity: ${feature.properties.severity}
>             Status: ${feature.properties.status}
>             Headline: ${feature.properties.headline}
>         """.trimIndent()
>     }
> }
>
> // Extension function to fetch forecast information for given latitude and longitude
> suspend fun HttpClient.getForecast(latitude: Double, longitude: Double): List<String> {
>     val points = this.get("/points/$latitude,$longitude").body<PointsResponse>()
>     val forecastUrl = points.properties.forecast ?: error("No forecast URL available")
>     val forecast = this.get(forecastUrl).body<ForecastResponse>()
>     return forecast.properties.periods.map { period ->
>         """
>             ${period.name}:
>             Temperature: ${period.temperature}°${period.temperatureUnit}
>             Wind: ${period.windSpeed} ${period.windDirection}
>             ${period.shortForecast}
>         """.trimIndent()
>     }
> }
>
> @Serializable
> data class PointsResponse(val properties: PointsProperties)
>
> @Serializable
> data class PointsProperties(val forecast: String? = null)
>
> @Serializable
> data class ForecastResponse(val properties: ForecastProperties)
>
> @Serializable
> data class ForecastProperties(val periods: List<ForecastPeriod> = emptyList())
>
> @Serializable
> data class ForecastPeriod(
>     val name: String? = null,
>     val temperature: Int? = null,
>     val temperatureUnit: String? = null,
>     val windSpeed: String? = null,
>     val windDirection: String? = null,
>     val shortForecast: String? = null,
> )
>
> @Serializable
> data class AlertsResponse(val features: List<AlertFeature> = emptyList())
>
> @Serializable
> data class AlertFeature(val properties: AlertProperties)
>
> @Serializable
> data class AlertProperties(
>     val event: String? = null,
>     val areaDesc: String? = null,
>     val severity: String? = null,
>     val status: String? = null,
>     val headline: String? = null,
> )
> ```
>
> ### Implementing tool execution
>
> The tool execution handler is responsible for actually executing the logic of each tool. Let's add it:
>
> ```kotlin theme={null}
> // Register weather tools
>
> server.addTool(
>     name = "get_alerts",
>     description = "Get weather alerts for a US state. Input is a two-letter US state code (e.g. CA, NY)",
>     inputSchema = ToolSchema(
>         properties = buildJsonObject {
>             putJsonObject("state") {
>                 put("type", "string")
>                 put("description", "Two-letter US state code (e.g. CA, NY)")
>             }
>         },
>         required = listOf("state"),
>     ),
> ) { request ->
>     val state = request.arguments?.get("state")?.jsonPrimitive?.content
>         ?: return@addTool CallToolResult(
>             content = listOf(TextContent("The 'state' parameter is required.")),
>             isError = true,
>         )
>
>     val alerts = httpClient.getAlerts(state)
>     CallToolResult(content = alerts.map { TextContent(it) })
> }
>
> server.addTool(
>     name = "get_forecast",
>     description = "Get weather forecast for a location. Note: only US locations are supported by the NWS API.",
>     inputSchema = ToolSchema(
>         properties = buildJsonObject {
>             putJsonObject("latitude") {
>                 put("type", "number")
>                 put("description", "Latitude of the location")
>             }
>             putJsonObject("longitude") {
>                 put("type", "number")
>                 put("description", "Longitude of the location")
>             }
>         },
>         required = listOf("latitude", "longitude"),
>     ),
> ) { request ->
>     val latitude = request.arguments?.get("latitude")?.jsonPrimitive?.doubleOrNull
>     val longitude = request.arguments?.get("longitude")?.jsonPrimitive?.doubleOrNull
>     if (latitude == null || longitude == null) {
>         return@addTool CallToolResult(
>             content = listOf(TextContent("The 'latitude' and 'longitude' parameters are required.")),
>             isError = true,
>         )
>     }
>
>     val forecast = httpClient.getForecast(latitude, longitude)
>     CallToolResult(content = forecast.map { TextContent(it) })
> }
> ```
>
> ### Running the server
>
> Finally, implement the main function to run the server:
>
> ```kotlin theme={null}
> fun main() = runMcpServer()
> ```
>
> You can run the server directly during development:
>
> ```bash theme={null}
> ./gradlew run
> ```
>
> For production use, build the shadow JAR:
>
> ```bash theme={null}
> ./gradlew build
> java -jar build/libs/weather-all.jar
> ```
>
> Let's now test your server from an existing MCP host, Claude for Desktop.
>
> ## Testing your server with Claude for Desktop
>
> First, make sure you have Claude for Desktop installed. [You can install the latest version
> here.](https://claude.ai/download) If you already have Claude for Desktop, **make sure it's updated to the latest version.**
>
> We'll need to configure Claude for Desktop for whichever MCP servers you want to use.
> To do this, open your Claude for Desktop App configuration at `~/Library/Application Support/Claude/claude_desktop_config.json` in a text editor.
> Make sure to create the file if it doesn't exist.
>
> For example, if you have [VS Code](https://code.visualstudio.com/) installed:
>
> ```bash Linux theme={null}
> code ~/.config/Claude/claude_desktop_config.json
> ```
>
> ```bash macOS theme={null}
> code ~/Library/Application\ Support/Claude/claude_desktop_config.json
> ```
>
> ```powershell Windows theme={null}
> code $env:AppData\Claude\claude_desktop_config.json
> ```
>
> You'll then add your servers in the `mcpServers` key.
> The MCP UI elements will only show up in Claude for Desktop if at least one server is properly configured.
>
> In this case, we'll add our single weather server like so:
>
> ```json macOS/Linux theme={null}
> {
>   "mcpServers": {
>     "weather": {
>       "command": "java",
>       "args": [
>         "-jar",
>         "/ABSOLUTE/PATH/TO/PARENT/FOLDER/weather/build/libs/weather-all.jar"
>       ]
>     }
>   }
> }
> ```
>
> ```json Windows theme={null}
> {
>   "mcpServers": {
>     "weather": {
>       "command": "java",
>       "args": [
>         "-jar",
>         "C:\\PATH\\TO\\PARENT\\FOLDER\\weather\\build\\libs\\weather-all.jar"
>       ]
>     }
>   }
> }
> ```
>
> This tells Claude for Desktop:
>
> 1. There's an MCP server named "weather"
> 2. Launch it by running `java -jar /ABSOLUTE/PATH/TO/PARENT/FOLDER/weather/build/libs/weather-all.jar`
>
> Save the file, and restart **Claude for Desktop**.

### Test with commands

Ask Claude for Desktop these questions. It should call the tools in your `weather` server:

* What's the weather in Sacramento?
* What are the active weather alerts in Texas?

![](https://mintcdn.com/mcp/4ZXF1PrDkEaJvXpn/images/current-weather.png?fit=max\&auto=format\&n=4ZXF1PrDkEaJvXpn\&q=85\&s=dce7b2f8a06c20ba358e4bd2e75fa4c7)

![](https://mintcdn.com/mcp/4ZXF1PrDkEaJvXpn/images/weather-alerts.png?fit=max\&auto=format\&n=4ZXF1PrDkEaJvXpn\&q=85\&s=c4762bf2bd84a8781846d2965af3e4a4)

If it doesn't, see [Troubleshooting](#troubleshooting).

> [!NOTE]
>
> Since this is the US National Weather service, the queries will only work for US locations.

## What's happening under the hood

When you ask a question:

1. The client sends your question to Claude
2. Claude analyzes the available tools and decides which one(s) to use
3. The client executes the chosen tool(s) through the MCP server
4. The results are sent back to Claude
5. Claude formulates a natural language response
6. The response is displayed to you!

## Troubleshooting

> [accordion] Claude for Desktop Integration Issues
>
> **Getting logs from Claude for Desktop**
>
> Claude.app logging related to MCP is written to log files in `~/Library/Logs/Claude` (macOS) or `~/.config/Claude/logs/` (Linux):
>
> * `mcp.log` will contain general logging about MCP connections and connection failures.
> * Files named `mcp-server-SERVERNAME.log` will contain the stderr output from the named server. Stdio servers may use stderr for all their logging, so these files are not limited to errors.
>
> You can run the following command to list recent logs and follow along with any new ones:
>
> ```bash macOS theme={null}
> # Check Claude's logs for errors
> tail -n 20 -f ~/Library/Logs/Claude/mcp*.log
> ```
>
> ```bash Linux theme={null}
> # Check Claude's logs for errors
> tail -n 20 -f ~/.config/Claude/logs/mcp*.log
> ```
>
> **Server not showing up in Claude**
>
> 1. Check your `claude_desktop_config.json` file syntax
>
> 2. Make sure the path to your project is absolute and not relative
>
> 3. Restart Claude for Desktop completely
>
> > [!WARNING]
> >
> > To properly restart Claude for Desktop, you must fully quit the application:
> >
> > * **Windows**: Right-click the Claude icon in the system tray (which may be hidden in the "hidden icons" menu) and select "Quit" or "Exit".
> > * **macOS**: Use Cmd+Q or select "Quit Claude" from the menu bar.
> > * **Linux**: Right-click the Claude icon in the system tray and select "Quit", or run `pkill -f claude-desktop` from a terminal.
> >
> > Simply closing the window does not fully quit the application, and your MCP server configuration changes will not take effect.
>
> **Tool calls failing silently**
>
> If Claude attempts to use the tools but they fail:
>
> 1. Check Claude's logs for errors
> 2. Verify your server builds and runs without errors
> 3. Try restarting Claude for Desktop
>
> **None of this is working. What do I do?**
>
> Please refer to our [debugging guide](/docs/2026-07-28/tools/debugging) for better debugging tools and more detailed guidance.

> [accordion] Weather API Issues
>
> **Error: Failed to retrieve grid point data**
>
> This usually means either:
>
> 1. The coordinates are outside the US
> 2. The NWS API is having issues
> 3. You're being rate limited
>
> Fix:
>
> * Verify you're using US coordinates
> * Add a small delay between requests
> * Check the NWS API status page
>
> **Error: No active alerts for \[STATE]**
>
> This isn't an error - it just means there are no current weather alerts for that state. Try a different state or check during severe weather.

> [!NOTE]
>
> For more advanced troubleshooting, check out our guide on [Debugging MCP](/docs/2026-07-28/tools/debugging)

## Next steps

> [card] [Building a client](/docs/2026-07-28/develop/build-client)
>
> Learn how to build your own MCP client that can connect to your server

> [card] [Example servers](/examples)
>
> Check out our gallery of official MCP servers and implementations

> [card] [Debugging Guide](/docs/2026-07-28/tools/debugging)
>
> Learn how to effectively debug MCP servers and integrations

> [card] [Build with Agent Skills](/docs/2026-07-28/develop/build-with-agent-skills)
>
> Use agent skills to guide AI coding assistants through server design