# Build with Agent Skills
Source: https://modelcontextprotocol.io/docs/2026-07-28/develop/build-with-agent-skills

Use agent skills to guide AI coding assistants through MCP server design and implementation

[Agent skills](https://agentskills.io/home) are portable instruction sets that
give AI coding assistants domain knowledge for a task. For MCP development,
they encode the design decisions (deployment model, tool patterns, auth) so
your agent can interrogate your use case and scaffold a server that fits.

## Available skills

A reference set of MCP development skills is available as the
[`mcp-server-dev` plugin](https://github.com/anthropics/claude-plugins-official/tree/main/plugins/mcp-server-dev).
It provides three composing skills:

| Skill | Purpose |
| - | - |
| `build-mcp-server` | Entry point. Interrogates the use case, picks a deployment model and tool-design pattern, routes to specialized skills. |
| `build-mcp-app` | Adds interactive UI widgets (forms, pickers, dashboards) rendered inline in chat. |
| `build-mcpb` | Packages a local stdio server with its runtime so users can install it without Node or Python. |

Each skill ships a `SKILL.md` file plus a `references/` folder of supporting
material (auth flows, tool-design patterns, widget templates, manifest schemas)
that the agent reads on demand. The files follow the open format and work with
any agent that implements the standard. For example, to install them in Claude
Code:

```bash theme={null}
/plugin marketplace add anthropics/claude-plugins-official
/plugin install mcp-server-dev
```

For other agents, check your skills or extensions catalog, or clone the
[skill directories](https://github.com/anthropics/claude-plugins-official/tree/main/plugins/mcp-server-dev/skills)
(`SKILL.md` plus `references/`) into your agent's skills location.

## Start a build

With the skills installed, ask your agent to help you build an MCP server. The
entry skill triggers on natural-language requests, or you can invoke it
directly using your agent's skill-invocation syntax.

The skill runs a short discovery phase before writing any code. Expect
questions about:

* **What it connects to** — a cloud API, a local process, the filesystem, hardware
* **Who will use it** — just you, your team, or anyone who installs it
* **Action surface size** — a handful of operations versus wrapping a large API
* **User interaction needs** — plain text results, structured input via
  [elicitation](/specification/2026-07-28/client/elicitation), or rich UI widgets
* **Upstream auth** — API keys, OAuth 2.0, or none

If your opening message already covers these, the agent skips ahead to the
recommendation.

## Deployment paths

Based on discovery, the skill recommends one of four paths and scaffolds
accordingly:

**Remote [Streamable HTTP](/specification/2026-07-28/basic/transports/streamable-http)**
is the default for anything wrapping a cloud API. Zero install friction, one
deployment serves all users, and OAuth flows work properly because the server
can handle redirects and token storage. The reference skill includes scaffolds
for Cloudflare Workers and portable Express/FastMCP setups.

**[MCP apps](/extensions/apps/overview)** extend a server with interactive
widgets rendered in chat, such as searchable pickers, charts, and live
dashboards. The skill hands off to `build-mcp-app` when
[elicitation's](/specification/2026-07-28/client/elicitation) flat-form constraints
don't fit.

**[MCP Bundles (MCPB)](https://github.com/modelcontextprotocol/mcpb)** package a
local server together with its runtime as a single `.mcpb` archive, so users
can install it without setting up Node or Python. Use this path when the server
must touch the user's machine: reading local files, driving desktop apps, or
talking to localhost services. The skill hands off to `build-mcpb`.

**Local [stdio](/specification/2026-07-28/basic/transports/stdio)** remains available
for prototyping, with a noted upgrade path to MCPB when you're ready to
distribute.

## Next steps

Once your agent scaffolds the server, iterate on tool descriptions and error
handling, then test and ship:

> [card] [MCP Inspector](/docs/2026-07-28/tools/inspector)
>
> Test your server's tools, resources, and prompts interactively

> [card] [Connect to a client](/docs/2026-07-28/develop/connect-local-servers)
>
> Wire your server into an MCP client via local or remote configuration

> [card] [Publish to the Registry](/registry/quickstart)
>
> Make your server discoverable in the MCP Registry