# Connect to local MCP servers
Source: https://modelcontextprotocol.io/docs/2026-07-28/develop/connect-local-servers

Learn how to extend Claude Desktop with local MCP servers to enable file system access and other powerful integrations

Model Context Protocol (MCP) servers extend AI applications' capabilities by providing secure, controlled access to local resources and tools. Many clients support MCP, enabling diverse integration possibilities across different platforms and applications.

This guide demonstrates how to connect to local MCP servers using Claude Desktop as an example, one of the many clients that support MCP. While we focus on Claude Desktop's implementation, the concepts apply broadly to other MCP-compatible clients. By the end of this tutorial, Claude will be able to interact with files on your computer, create new documents, organize folders, and search through your file system—all with your explicit permission for each action.

![Claude Desktop with filesystem integration showing file management capabilities](https://mintcdn.com/mcp/4ZXF1PrDkEaJvXpn/images/quickstart-filesystem.png?fit=max\&auto=format\&n=4ZXF1PrDkEaJvXpn\&q=85\&s=629d7e754dc358d71a408d6ce970c1b1)

## Prerequisites

Before starting this tutorial, ensure you have the following installed on your system:

### Claude Desktop

Download and install [Claude Desktop](https://claude.ai/download) for your operating system. Claude Desktop is available for macOS, Windows, and Linux.

If you already have Claude Desktop installed, verify you're running the latest version by clicking the Claude menu and selecting "Check for Updates..."

### Node.js

The Filesystem Server and many other MCP servers require Node.js to run. Verify your Node.js installation by opening a terminal or command prompt and running:

```bash theme={null}
node --version
```

If Node.js is not installed, download it from [nodejs.org](https://nodejs.org/). We recommend the LTS (Long Term Support) version for stability. The Filesystem Server requires Node.js 24 or later.

## Understanding MCP Servers

MCP servers are programs that run on your computer and provide specific capabilities to Claude Desktop through a standardized protocol. Each server exposes tools that Claude can use to perform actions, with your approval. The Filesystem Server we'll install provides tools for:

* Reading file contents and directory structures
* Creating new files and directories
* Moving and renaming files
* Searching for files by name or content

All actions require your explicit approval before execution, ensuring you maintain full control over what Claude can access and modify.

## Installing the Filesystem Server

The process involves configuring Claude Desktop to automatically start the Filesystem Server whenever you launch the application. This configuration is done through a JSON file that tells Claude Desktop which servers to run and how to connect to them.

**1. Open Claude Desktop Settings**

Start by accessing the Claude Desktop settings. Click on the Claude menu in your system's menu bar (not the settings within the Claude window itself) and select "Settings..."

On macOS, this appears in the top menu bar:

![Claude Desktop menu showing Settings option](https://mintcdn.com/mcp/4ZXF1PrDkEaJvXpn/images/quickstart-menu.png?fit=max\&auto=format\&n=4ZXF1PrDkEaJvXpn\&q=85\&s=0c8b57e0e17af3624b6762a3ea944c8e)

This opens the Claude Desktop configuration window, which is separate from your Claude account settings.

**2. Access Developer Settings**

In the Settings window, navigate to the "Developer" tab in the left sidebar. This section contains options for configuring MCP servers and other developer features.

Click the "Edit Config" button to open the configuration file:

![Developer settings showing Edit Config button](https://mintcdn.com/mcp/4ZXF1PrDkEaJvXpn/images/quickstart-developer.png?fit=max\&auto=format\&n=4ZXF1PrDkEaJvXpn\&q=85\&s=0fb595490a2f9e15c0301e771a57446c)

This action creates a new configuration file if one doesn't exist, or opens your existing configuration. The file is located at:

* **macOS**: `~/Library/Application Support/Claude/claude_desktop_config.json`
* **Windows**: `%APPDATA%\Claude\claude_desktop_config.json`
* **Linux**: `~/.config/Claude/claude_desktop_config.json`

**3. Configure the Filesystem Server**

Replace the contents of the configuration file with the following JSON structure. This configuration tells Claude Desktop to start the Filesystem Server with access to specific directories:

```json macOS theme={null}
{
  "mcpServers": {
    "filesystem": {
      "command": "npx",
      "args": [
        "-y",
        "@modelcontextprotocol/server-filesystem@2.4.1",
        "/Users/username/Desktop",
        "/Users/username/Downloads"
      ]
    }
  }
}
```

```json Windows theme={null}
{
  "mcpServers": {
    "filesystem": {
      "command": "npx",
      "args": [
        "-y",
        "@modelcontextprotocol/server-filesystem@2.4.1",
        "C:\\Users\\username\\Desktop",
        "C:\\Users\\username\\Downloads"
      ]
    }
  }
}
```

Replace `username` with your actual computer username. The paths listed in the `args` array specify which directories the Filesystem Server can access. You can modify these paths or add additional directories as needed.

> [!TIP]
>
> **Understanding the Configuration**
>
> * `"filesystem"`: A friendly name for the server that appears in Claude Desktop
> * `"command": "npx"`: Uses Node.js's npx tool to run the server
> * `"-y"`: Automatically confirms the installation of the server package
> * `"@modelcontextprotocol/server-filesystem@2.4.1"`: The package name and exact version of the Filesystem Server
> * The remaining arguments: Directories the server is allowed to access

> [!NOTE]
>
> **Pin the Version**
>
> Always specify an exact version, as shown above. Check the package's [npm page](https://www.npmjs.com/package/@modelcontextprotocol/server-filesystem) for the current version, and update the pin when a security fix is released. The pin doesn't cover the package's dependencies. See [Local Server Security](/docs/2026-07-28/tutorials/security/local-server-security#check-provenance-before-you-install).

> [!WARNING]
>
> **Security Consideration**
>
> Only grant access to directories you're comfortable with Claude reading and modifying. The server runs with your user account permissions, so it can perform any file operations you can perform manually.

**4. Restart Claude Desktop**

After saving the configuration file, completely quit Claude Desktop and restart it. The application needs to restart to load the new configuration and start the MCP server.

Upon successful restart, click the "Add files, connectors, and more /" indicator ![](https://mintcdn.com/mcp/cpXzQjUOzyH0mCNH/images/claude-add-files-connectors-and-more.png?fit=max\&auto=format\&n=cpXzQjUOzyH0mCNH\&q=85\&s=53acf21f6807dd5323b70b84b5d98d8a) in the bottom-left corner of the conversation input box:

![Claude Desktop interface showing MCP server indicator](https://mintcdn.com/mcp/akpggzunDlIcY2im/images/quickstart-slider.png?fit=max\&auto=format\&n=akpggzunDlIcY2im\&q=85\&s=a1ebd4259cff2a7472171885f2edc035)

Click on this indicator, then move the mouse over "Connectors" and click "Manage connectors". Select "filesystem" from the connector list to view the Filesystem Server's available tools:

![Available filesystem tools in Claude Desktop](https://mintcdn.com/mcp/cpXzQjUOzyH0mCNH/images/quickstart-tools.png?fit=max\&auto=format\&n=cpXzQjUOzyH0mCNH\&q=85\&s=212a63d76daba170d52db0d2f6f582be)

If the Filesystem Server doesn't connect, refer to the [Troubleshooting](#troubleshooting) section for debugging steps.

## Using the Filesystem Server

With the Filesystem Server connected, Claude can now interact with your file system. Try these example requests to explore the capabilities:

### File Management Examples

* **"Can you write a poem and save it to my desktop?"** - Claude will compose a poem and create a new text file on your desktop
* **"What work-related files are in my downloads folder?"** - Claude will scan your downloads and identify work-related documents
* **"Please organize all images on my desktop into a new folder called 'Images'"** - Claude will create a folder and move image files into it

### How Approval Works

Before executing any file system operation, Claude will request your approval. This ensures you maintain control over all actions:

![Claude requesting approval to perform a file operation](https://mintcdn.com/mcp/4ZXF1PrDkEaJvXpn/images/quickstart-approve.png?fit=max\&auto=format\&n=4ZXF1PrDkEaJvXpn\&q=85\&s=98cc6e9dfe885fbd6e9bfae40601e494)

Review each request carefully before approving. You can always deny a request if you're not comfortable with the proposed action.

## Troubleshooting

If you encounter issues setting up or using the Filesystem Server, these solutions address common problems:

> [accordion] Server not showing up in Claude
>
> 1. Restart Claude Desktop completely
> 2. Check your `claude_desktop_config.json` file syntax
> 3. Make sure the file paths included in `claude_desktop_config.json` are valid and that they are absolute and not relative
> 4. Look at [logs](#getting-logs-from-claude-desktop) to see why the server is not connecting
> 5. In your command line, try manually running the server (replacing `username` as you did in `claude_desktop_config.json`) to see if you get any errors:
>
> ```bash macOS/Linux theme={null}
> npx -y @modelcontextprotocol/server-filesystem@2.4.1 /Users/username/Desktop /Users/username/Downloads
> ```
>
> ```powershell Windows theme={null}
> npx -y @modelcontextprotocol/server-filesystem@2.4.1 C:\Users\username\Desktop C:\Users\username\Downloads
> ```

> [accordion] Getting logs from Claude Desktop
>
> Claude.app logging related to MCP is written to log files in:
>
> * macOS: `~/Library/Logs/Claude`
>
> * Windows: `%APPDATA%\Claude\logs`
>
> * Linux: `~/.config/Claude/logs`
>
> * `mcp.log` will contain general logging about MCP connections and connection failures.
>
> * Files named `mcp-server-SERVERNAME.log` will contain the stderr output from the named server. Stdio servers may use stderr for all their logging, so these files are not limited to errors.
>
> You can run the following command to list recent logs and follow along with any new ones (on Windows, it will only show recent logs):
>
> ```bash macOS theme={null}
> tail -n 20 -f ~/Library/Logs/Claude/mcp*.log
> ```
>
> ```bash Linux theme={null}
> tail -n 20 -f ~/.config/Claude/logs/mcp*.log
> ```
>
> ```powershell Windows theme={null}
> type "$env:AppData\Claude\logs\mcp*.log"
> ```

> [accordion] Tool calls failing silently
>
> If Claude attempts to use the tools but they fail:
>
> 1. Check Claude's logs for errors
> 2. Verify your server builds and runs without errors
> 3. Try restarting Claude Desktop

> [accordion] None of this is working. What do I do?
>
> Please refer to our [debugging guide](/docs/2026-07-28/tools/debugging) for better debugging tools and more detailed guidance.

> [accordion] ENOENT error and `$\{APPDATA\}` in paths on Windows
>
> If your configured server fails to load, and you see within its logs an error referring to `${APPDATA}` within a path, you may need to add the expanded value of `%APPDATA%` to your `env` key in `claude_desktop_config.json`:
>
> ```json theme={null}
> {
>   "mcpServers": {
>     "filesystem": {
>       "command": "npx",
>       "args": [
>         "-y",
>         "@modelcontextprotocol/server-filesystem@2.4.1",
>         "C:\\Users\\username\\Desktop",
>         "C:\\Users\\username\\Downloads"
>       ],
>       "env": {
>         "APPDATA": "C:\\Users\\username\\AppData\\Roaming"
>       }
>     }
>   }
> }
> ```
>
> With this change in place, launch Claude Desktop once again.
>
> > [!WARNING]
> >
> > **npm should be installed globally**
> >
> > The `npx` command may continue to fail if you have not installed npm globally. If npm is already installed globally, you will find `%APPDATA%\npm` exists on your system. If not, you can install npm globally by running the following command:
> >
> > ```bash theme={null}
> > npm install -g npm
> > ```

## Next Steps

Now that you've successfully connected Claude Desktop to a local MCP server, explore these options to expand your setup:

> [card] [Explore other servers](https://registry.modelcontextprotocol.io/)
>
> Browse the servers published to the MCP Registry

> [card] [Build your own server](/docs/2026-07-28/develop/build-server)
>
> Create custom MCP servers tailored to your specific workflows and
> integrations

> [card] [Connect to remote servers](/docs/2026-07-28/develop/connect-remote-servers)
>
> Learn how to connect Claude to remote MCP servers for cloud-based tools and
> services

> [card] [Understand the protocol](/docs/2026-07-28/learn/architecture)
>
> Dive deeper into how MCP works and its architecture