# Connect to remote MCP Servers
Source: https://modelcontextprotocol.io/docs/2026-07-28/develop/connect-remote-servers

Learn how to connect Claude to remote MCP servers and extend its capabilities with internet-hosted tools and data sources

Remote MCP servers extend AI applications' capabilities beyond your local environment, providing access to internet-hosted tools, services, and data sources. By connecting to remote MCP servers, you transform AI assistants from helpful tools into informed teammates capable of handling complex, multi-step projects with real-time access to external resources.

Many clients now support remote MCP servers, enabling a wide range of integration possibilities. This guide demonstrates how to connect to remote MCP servers using [Claude](https://claude.ai/) as an example, one of the many clients that support MCP. While we focus on Claude's implementation through Custom Connectors, the concepts apply broadly to other MCP-compatible clients.

## Understanding Remote MCP Servers

Remote MCP servers function similarly to local MCP servers but are hosted on the internet rather than your local machine. They expose tools, prompts, and resources that Claude can use to perform tasks on your behalf. These servers can integrate with various services such as project management tools, documentation systems, code repositories, and any other API-enabled service.

The key advantage of remote MCP servers is their accessibility. Unlike local servers that require installation and configuration on each device, remote servers are available from any MCP client with an internet connection. This makes them ideal for web-based AI applications, integrations that emphasize ease of use, and services that require server-side processing or authentication.

## What are Custom Connectors?

Custom Connectors serve as the bridge between Claude and remote MCP servers. They allow you to connect Claude directly to the tools and data sources that matter most to your workflows, enabling Claude to operate within your favorite software and draw insights from the complete context of your external tools.

With Custom Connectors, you can:

* [Connect Claude to existing remote MCP servers](https://support.claude.com/en/articles/11175166-getting-started-with-custom-connectors-using-remote-mcp) provided by third-party developers
* [Build your own remote MCP servers to connect with any tool](/docs/2026-07-28/develop/build-server)

## Connecting to a Remote MCP Server

The process of connecting Claude to a remote MCP server involves adding a Custom Connector through the [Claude interface](https://claude.ai/). This establishes a secure connection between Claude and your chosen remote server.

**1. Navigate to Connector Settings**

Open Claude Desktop or Claude in your browser, then navigate to the settings page:

* **Desktop**: Either use the keyboard shortcut `Ctrl+Comma` or click the top-left menu icon ![](https://mintcdn.com/mcp/cpXzQjUOzyH0mCNH/images/claude-desktop-hamburger-menu-icon.png?fit=max\&auto=format\&n=cpXzQjUOzyH0mCNH\&q=85\&s=66e498f668362c79f829a07b5ce863c8), hover over "File", and select "Settings"
* **Browser**: Either use the keyboard shortcut `⌘⇧,` (*macOS*) or click on your profile icon, and select "Settings" from the menu

Once you're in the settings page, click "Connectors" in the sidebar. This displays your currently configured connectors and provides options for adding new ones.

**2. Add a Custom Connector**

In the Connectors section, click the "Add" button at the top-right of the window, then select "Add custom connector" from the dropdown. This begins the connection process. To follow along, copy/paste the URL below:

```text Example Remote Server theme={null}
https://example-server.modelcontextprotocol.io/mcp
```

![Add custom connector button in Claude settings](https://mintcdn.com/mcp/4ZXF1PrDkEaJvXpn/images/quickstart-remote/1-add-connector.png?fit=max\&auto=format\&n=4ZXF1PrDkEaJvXpn\&q=85\&s=b5ae9b23164875bbaa3aff4c178cdc64)

A dialog will appear prompting you to enter the remote MCP server URL. This URL should be provided by the server developer or administrator. Enter the complete URL, ensuring it includes the proper protocol (https\://) and any necessary path components.

![Dialog for entering remote MCP server URL](https://mintcdn.com/mcp/4ZXF1PrDkEaJvXpn/images/quickstart-remote/2-connect.png?fit=max\&auto=format\&n=4ZXF1PrDkEaJvXpn\&q=85\&s=0934f16d8e016cade8e560c8f89d011b)

After entering the URL, click "Add" to proceed with the connection.

**3. Complete Authentication**

Most remote MCP servers require authentication to ensure secure access to their resources. The authentication process varies depending on the server implementation but commonly involves OAuth, API keys, or username/password combinations.

![Authentication screen for remote MCP server](https://mintcdn.com/mcp/4ZXF1PrDkEaJvXpn/images/quickstart-remote/3-auth.png?fit=max\&auto=format\&n=4ZXF1PrDkEaJvXpn\&q=85\&s=89af6e1b85718637231388697cc7b015)

Follow the authentication prompts provided by the server. This may redirect you to a third-party authentication provider or display a form within Claude. Once authentication is complete, Claude will establish a secure connection to the remote server.

**4. Access Resources and Prompts**

After successful connection, the remote server’s resources and prompts become available in your Claude conversations. You can access these by clicking the "Add files, connectors, and more /" indicator ![](https://mintcdn.com/mcp/cpXzQjUOzyH0mCNH/images/claude-add-files-connectors-and-more.png?fit=max\&auto=format\&n=cpXzQjUOzyH0mCNH\&q=85\&s=53acf21f6807dd5323b70b84b5d98d8a) in the bottom-left corner of the message input area. Then hover over "Connectors", move the cursor over "Add to Example Remote Server", where hovering displays the attachment menu.

![Attachment menu showing available resources](https://mintcdn.com/mcp/cpXzQjUOzyH0mCNH/images/quickstart-remote/4-select-resources-menu.png?fit=max\&auto=format\&n=cpXzQjUOzyH0mCNH\&q=85\&s=e5fa85174f8acbadbd709bac66f42d5c)

The menu displays all available resources and prompts from your connected server. Select the items you want to include in your conversation. These resources provide Claude with context and information from your external tools.

![Selecting specific resources and prompts from the menu](https://mintcdn.com/mcp/cpXzQjUOzyH0mCNH/images/quickstart-remote/5-select-prompts-resources.png?fit=max\&auto=format\&n=cpXzQjUOzyH0mCNH\&q=85\&s=68722669d9e18252756885c703e4f221)

**5. Configure Tool Permissions**

Remote MCP servers often expose multiple tools with varying capabilities. You can control which tools Claude is allowed to use by configuring permissions in the connector settings. This ensures Claude only performs actions you've explicitly authorized.

![Tool permission configuration interface](https://mintcdn.com/mcp/cpXzQjUOzyH0mCNH/images/quickstart-remote/6-configure-tools.png?fit=max\&auto=format\&n=cpXzQjUOzyH0mCNH\&q=85\&s=5cfd8b2c5d06e7e3699eac24c68d090e)

Navigate back to the Connectors settings and click on your connected server. Here you can enable or disable specific tools, set usage limits, and configure other security parameters according to your needs.

## Best Practices for Using Remote MCP Servers

When working with remote MCP servers, consider these recommendations to ensure a secure and efficient experience:

**Security considerations**: Always verify the authenticity of remote MCP servers before connecting. Only connect to servers from trusted sources, and review the permissions requested during authentication. Be cautious about granting access to sensitive data or systems.

**Managing multiple connectors**: You can connect to multiple remote MCP servers simultaneously. Organize your connectors by purpose or project to maintain clarity. Regularly review and remove connectors you no longer use to keep your workspace organized and secure.

## Next Steps

Now that you've connected Claude to a remote MCP server, you can explore its capabilities in your conversations. Try using the connected tools to automate tasks, access external data, or integrate with your existing workflows.

> [card] [Build your own remote server](/docs/2026-07-28/develop/build-server)
>
> Create custom remote MCP servers to integrate with proprietary tools and
> services

> [card] [Explore available servers](https://registry.modelcontextprotocol.io/)
>
> Browse the servers published to the MCP Registry

> [card] [Connect local servers](/docs/2026-07-28/develop/connect-local-servers)
>
> Learn how to connect Claude Desktop to local MCP servers for direct system
> access

> [card] [Understand the architecture](/docs/2026-07-28/learn/architecture)
>
> Dive deeper into how MCP works and its architecture

Remote MCP servers unlock powerful possibilities for extending Claude's capabilities. As you become familiar with these integrations, you'll discover new ways to streamline your workflows and accomplish complex tasks more efficiently.